# Manage plugins for your organization
Source: https://claude.com/docs/plugins/admin

Control which plugins members of your Team or Enterprise organization can use in claude.ai and Cowork: see what you have, add your own, and set availability.

Owners of a [Team or Enterprise](https://claude.com/pricing) organization decide which plugins members can use in claude.ai and Cowork from [**Organization settings > Plugins & skills**](https://claude.ai/admin-settings/skills). You set each plugin's availability: hidden, available for members to install, installed for everyone, or required. You can also add your organization's own plugins from a GitHub or GitLab repository or a zip file.

This page is for Owners, and for Enterprise members whose role includes managing the organization's plugins.

> [!NOTE]
>
> * If you set plugin policy for the Claude Code command line, see [managed settings](https://code.claude.com/docs/en/plugins/org) in the Claude Code docs
> * If you want one plugin to reach members in claude.ai and Cowork and developers in the Claude Code command line, and need to decide between this page and managed settings, or use the two together, see [Roll out a plugin to your whole organization](/docs/plugins/org-rollout)
> * If you run Claude Desktop on your own model provider, see [MCP, plugins, skills, and hooks](/docs/third-party/claude-desktop/extensions)

To start, go to [**Plugins & skills** or **Plugins**](https://claude.ai/admin-settings/skills?tab=inventory) in **Organization settings**. From there you can [review what your organization has](#review-your-organization%E2%80%99s-inventory), [set each plugin's availability](#set-availability), or [add your organization's own plugins](#add-your-own-plugins).

## Find your organization's plugin settings

On Team and Enterprise plans, Owners and Primary Owners manage your organization's plugins in **Organization settings**. On Enterprise, members whose custom role includes viewing or managing the organization's libraries can open these settings too. That permission is the **Libraries** row in the roles editor at **Organization settings > Roles**.

Tell which layout **Organization settings** has by what it lists:

* **A Plugins & skills page**: tabs such as **Inventory**, **Marketplaces**, **Requests**, and **Policy**
* **A Library group**: separate pages such as **Plugins**, **Marketplaces**, **Requests**, and **Policy**. The **Plugins** page lists what the **Inventory** tab lists on the **Plugins & skills** page
* **A Skills page beside Plugins and Marketplaces pages**: an earlier layout, whose pages and controls can differ from the ones in the other two layouts

On the **Plugins & skills** page or in the **Library** group, the links to these settings open the matching tab or page.

The role labeled **Admin** in your members list doesn't include these settings. With a role that only views libraries, you see them without the **Add** menu or **Add plugins** button and without the availability settings.

### Inventory

The [**Inventory**](https://claude.ai/admin-settings/skills?tab=inventory) tab, or the **Plugins** page, lists your organization's plugins and skills and who can use each one. This is where you [review what you have](#review-your-organization%E2%80%99s-inventory), [set availability](#set-availability), and [add your own plugins](#add-your-own-plugins).

### Marketplaces

The [**Marketplaces**](https://claude.ai/admin-settings/skills?tab=marketplaces) tab or page lists the repositories and catalogs your organization's plugins come from, with the sync status of each one. This is where you [re-sync a marketplace, turn on automatic sync, or remove a source](#manage-synced-marketplaces).

### Organization skills

The **Organization skills** tab holds skills your organization uploaded that haven't moved into the **Inventory** tab yet. It appears while your organization has some.

### Requests

The [**Requests**](https://claude.ai/admin-settings/skills?tab=requests) tab or page lists plugins and skills that members have asked to publish to your organization. This is where you [approve or deny them](#review-plugins-that-members-publish).

### Policy

The [**Policy**](https://claude.ai/admin-settings/skills?tab=policy) tab holds the switches for what members can do themselves: [create and add their own](#control-what-members-add-themselves), [share with each other](#let-members-share-plugins-with-each-other), and [publish to the organization](#review-plugins-that-members-publish). It also holds the **Skill and plugin security scanning** switch, which turns on the [security scan](/docs/plugins/scanning) whose result the **Inventory** tab shows, and the switch that [turns plugins and skills off for everyone](#turn-plugins-and-skills-off-for-everyone).

## Review your organization's inventory

The [**Inventory**](https://claude.ai/admin-settings/skills?tab=inventory) tab, or the **Plugins** page, lists the skills and plugins your organization governs in one table. The table includes what your organization uploaded or syncs from a marketplace, plugins from Anthropic's catalogs, which are Anthropic's default marketplaces, and what members created for themselves or shared.

Each row has these columns. Read across a row to see where an item came from and who has it:

* **Name**: the item's name, and for an item a member created, who created it
* **Source**: the marketplace or repository the item comes from, or **Member** for an item a member created
* **Security scan**: the result of the item's security scan. You see this column when [security scanning](#policy) is on. Otherwise the column is **Version**.
* **Capabilities**: the connectors and tools the item uses
* **Audience**: who can use the item, such as everyone or specific groups
* **Users (30d)**: how many people in your organization used the item in the last 30 days

Use the controls above the table to narrow it to the items you're looking for:

* **Search by name**: find an item by its name
* **Source**: show items from your organization's marketplaces, from Anthropic, or from members
* **Audience**: show items by who can use them
* **Add filter**: filter by **Author** to show one person's items. On the **Inventory** tab, you can also filter by **Type** to show only skills or only plugins
* **Sort**: order the table by **Newest**, **Name A–Z**, or **Most users**

### Open an item's page

Select a row to open the item's page. For an item your organization uploaded or syncs, the page shows:

* The item's availability and any group settings, which [Set availability](#set-availability) and [Limit to user groups on Enterprise](#limit-to-user-groups-on-enterprise) describe
* What the item connects to
* The item's versions, each with its date, who added it, and how it arrived, such as a GitHub push or an upload. To see what changed, open a version's menu and select **Compare with current**. To go straight to the versions from the table, open the menu at the end of the item's row and select **Version history**

The item's page shows this information in one of two forms:

* **Opened from the Inventory tab**: the item's page has sections such as **Connectors & tools** and **Version history**
* **Opened from the Plugins page**: the item's page shows the same information on tabs

When the item's security scan warns, fails, or couldn't run, a notice on the page gives the result and the reason. To run the scan again, open the menu on the item's page and select **Retry scan**.

To add a version of an item your organization uploaded, open the item's menu and select **Upload new version**. To remove an item your organization uploaded, use the delete option in the same menu.

For an item a member created for themselves, the page shows who created it, who they've shared it with, and any request to publish it.

### Roll back to an earlier version

For an item your organization uploads, you can make any earlier version the one members get:

**1. Open the item's version history**

Go to the [**Inventory**](https://claude.ai/admin-settings/skills?tab=inventory) tab of **Plugins & skills**, or to the **Plugins** page, in **Organization settings**. Open the menu at the end of the item's row and select **Version history**. The version members get now is marked **Current**.

**2. Compare the earlier version**

To see what an earlier version changes, open that version's menu and select **Compare with current**.

**3. Revert to the version**

Open the menu of the version you want, select **Revert to this version**, and confirm.

Members then get that version, and **Current** moves to it. Reverting deletes nothing, so every version stays in the list. To go forward again, open a newer version's menu and select **Make this the current version**.

Reverting isn't available for an item synced from a repository. Fix the plugin in the repository and push to the default branch. Then open the marketplace from [**Marketplaces**](https://claude.ai/admin-settings/skills?tab=marketplaces) in **Organization settings** and select **Re-sync**, or **Check for updates** if the button shows that instead. [Update through organization settings](/docs/plugins/org-rollout#update-through-organization-settings) has the steps.

While the repository is being fixed, you can [set the plugin's availability](#set-availability) to **Not available**. Members stop seeing the plugin and Claude stops loading it for them, including members who had it installed. If its folder is inside another plugin's folder, set the outer plugin to **Not available** too. On Enterprise, a group's own **Group access…** setting replaces the organization-wide one for that group's members, as [Limit to user groups on Enterprise](#limit-to-user-groups-on-enterprise) explains. Set any group that has one for this plugin to **Not available** as well. Set the availability back when the fix has synced. Don't use **Delete source** on the marketplace for this, because it permanently deletes every plugin in that marketplace for every member.

### Remove a file or sensitive information from all versions

Uploading a fix or reverting doesn't remove a file, because every version is kept. To remove the file, delete the plugin and add it again. If the plugin's folder is or was inside another plugin's folder, do the same for the outer plugin afterward, because its versions include the inner plugin's files.

> [!WARNING]
>
> If the file contained a password or key, change that first, since people may already have a copy.

To replace a plugin your organization uploaded, follow these steps:

**1. Delete the plugin**

Go to the [**Inventory**](https://claude.ai/admin-settings/skills?tab=inventory) tab of **Plugins & skills**, or to the **Plugins** page, in **Organization settings**. Delete the plugin from the menu at the end of its row.

**2. Upload the fixed plugin**

Upload the fixed plugin, as [Add your own plugins](#add-your-own-plugins) describes.

**3. Set its availability again**

[Set the plugin's availability](#set-availability) again, including any [group settings](#limit-to-user-groups-on-enterprise). Until you do, it uses the marketplace's **Default access**.

If a synced plugin is the only one in its marketplace, removing its entry deletes nothing. Instead, open the marketplace's menu in [**Marketplaces**](https://claude.ai/admin-settings/skills?tab=marketplaces) and use the delete option, such as **Delete source**. Then [connect the fixed repository](/docs/plugins/org-sync) and set availability again.

To replace any other plugin synced from a repository, follow these steps:

**1. Remove the plugin's entry**

Remove the plugin's entry from `marketplace.json`, then [sync the marketplace](#manage-synced-marketplaces).

**2. Check that the plugin is gone**

Check that the plugin is gone from the [**Inventory**](https://claude.ai/admin-settings/skills?tab=inventory) tab or the **Plugins** page.

**3. Add the fixed plugin back**

Add the fixed plugin back to `marketplace.json` and sync again. Then check its [availability](#set-availability) and any [group settings](#limit-to-user-groups-on-enterprise).

If you can't delete the plugin yet, [set it to **Not available**](#set-availability) for everyone, including [groups with their own setting](#limit-to-user-groups-on-enterprise). This hides it from members but doesn't delete anything. If its folder is or was inside another plugin's folder, do the same for the outer plugin. A plugin that an admin [added in Claude Tag](/docs/claude-tag/admins/add-connections#attach-plugins) can still load when Claude works in a Slack channel.

## Control which plugins members get

You set a plugin's availability, add your own plugins, manage synced marketplaces, decide what members can add, share, and publish, and set availability for user groups, all in **Organization settings**.

### Set availability

A plugin's availability decides whether members can see the plugin, install it if they want it, get it installed automatically, or must keep it on. In the plugin's row menu, this setting is labeled **Default access**. To set it:

**1. Open Inventory or Plugins**

Go to the [**Inventory**](https://claude.ai/admin-settings/skills?tab=inventory) tab of **Plugins & skills**, or to the **Plugins** page, in **Organization settings**.

**2. Open the plugin's menu**

Open the menu at the end of the plugin's row.

**3. Select Default access**

Select **Default access**.

**4. Choose a value**

Choose **Not available**, **Available to install**, **Installed by default**, or **Required**. If the menu shows **Available** and **Added by default**, those are **Available to install** and **Installed by default**.

The product shows the availability setting under other labels too: **Audience** in the table and **Group access…** for a user group.

Each availability value decides what members see and whether they can remove the plugin:

| Setting | What members see | Can members remove it |
| :- | :- | :- |
| **Not available** | Nothing; the plugin is hidden and can't be installed, though a plugin that an admin [added in Claude Tag](/docs/claude-tag/admins/add-connections#attach-plugins) can still load when Claude works in a Slack channel | Not applicable |
| **Available to install** | The plugin is listed for members to find, and they install it if they want it | Yes |
| **Installed by default** | The plugin is already installed for every member | Members can turn it off |
| **Required** | The plugin is installed and always on | No; members can't turn it off or remove it |

> [!NOTE]
>
> These settings apply to the whole plugin, not to one version. When you change a plugin from **Not available** to another setting, or give more groups access, the members who gain access can also open its earlier versions, including versions added while it was hidden. To take something out of every version, see [Remove a file or sensitive information from all versions](#remove-a-file-or-sensitive-information-from-all-versions).

Availability doesn't add a plugin's bundled connectors. If a plugin you install by default or require includes a connector, an Owner also adds that connector in [**Organization settings > Connectors**](https://claude.ai/admin-settings/connectors), and members then connect it with their own account.

> [!WARNING]
>
> If you want to hide a plugin, don't put it inside another plugin's folder. Members who can see the outer plugin can read the inner plugin's files, even when the inner plugin is **Not available**. Claude can also load the inner plugin's skills with the outer plugin, such as when a `skills` path in the outer plugin's `plugin.json` covers them.
>
> If one plugin's `source` in `marketplace.json` is `./`, every other plugin in that repository is inside its folder. Give each plugin a separate folder instead, such as `./plugins/legal` and `./plugins/finance`. The outer plugin's earlier versions keep the files after you move them. To take them out of every version, see [Remove a file or sensitive information from all versions](#remove-a-file-or-sensitive-information-from-all-versions).

You can set availability for plugins your organization owns and for plugins from Anthropic's catalogs. An item a member created for themselves has no availability setting.

In Claude Code sessions that sync the member's account plugins, a required plugin stays on as well. [Choose a rollout route](/docs/plugins/org-rollout#choose-a-rollout-route) says which sessions sync, and [Control which synced plugins load](https://code.claude.com/docs/en/plugins/loading#control-which-synced-plugins-load) in the Claude Code docs covers what the member sees there.

### Add your own plugins

Adding a plugin or skill of your own puts it on the **Inventory** tab or the **Plugins** page, private to your organization, where you then [set its availability](#set-availability) for members. To add one:

**1. Open Plugins & skills or Plugins**

Go to [**Plugins & skills** or **Plugins**](https://claude.ai/admin-settings/skills?tab=inventory) in **Organization settings**.

**2. Choose the source**

On the **Plugins & skills** page, select **Add**, then choose where the plugin or skill comes from:

* **Upload a skill** or **Create a skill**: one skill for your organization
* **Upload a plugin**: a plugin zip
* **Create a plugin**: a plugin you write in the browser
* **Sync from GitHub** or **Sync from GitLab**: a [plugin marketplace](https://code.claude.com/docs/en/plugins/create-marketplace) repository that contains your plugins
* **Add marketplace**: another source of plugins, such as one of Anthropic's catalogs

On the **Plugins** page, select **Add plugins**, then choose where the plugin or skill comes from:

* **Upload a file**: a plugin zip or a skill file
* **Create a plugin**: a plugin you write in the browser
* **Sync from GitHub** or **Sync from GitLab**: a [plugin marketplace](https://code.claude.com/docs/en/plugins/create-marketplace) repository that contains your plugins
* **Browse Anthropic sources**: one of Anthropic's catalogs

Where **Organization settings** has the **Plugins** page, add another marketplace with **Add marketplace** on the **Marketplaces** page.

A marketplace you add appears in [**Marketplaces**](https://claude.ai/admin-settings/skills?tab=marketplaces), and its plugins appear on the **Inventory** tab or the **Plugins** page. Adding plugins here doesn't publish them anywhere.

[Sync your organization's plugins from a repository](/docs/plugins/org-sync) covers the repository requirements for syncing, the GitLab setup, and how members receive the plugins without needing access to the repository themselves.

### Manage synced marketplaces

The [**Marketplaces**](https://claude.ai/admin-settings/skills?tab=marketplaces) tab or page in **Organization settings** lists each marketplace your organization's plugins come from, with its sync status and its number of items. Select a marketplace to open its page, where these controls decide when it syncs and what availability its plugins start with:

* **Re-sync**: sync the marketplace now. If the button shows **Check for updates** instead, select that. A marketplace syncs when you select this button or, with **Sync automatically** on, when someone pushes to the repository's default branch. Nothing syncs on a schedule. The same action is also in the marketplace's row menu on the **Marketplaces** tab or page
* **Sync automatically**: start a sync when someone pushes to the repository's default branch. It's in the **Sync** section, and it requires a webhook on the repository
* **Default access**: the availability for every plugin from this marketplace that doesn't have its own setting, including plugins added to it later. For Anthropic's directory, the choices are **Not available** and **Available to install** only

If a sync fails, the marketplace's page shows the date and the reason, with a **View affected items** link when the sync skipped any plugins.

#### Remove one of Anthropic's sources

You can remove a catalog source, such as Anthropic's directory or a partner catalog, so that members no longer see plugins from it:

**1. Open Marketplaces**

Go to [**Marketplaces**](https://claude.ai/admin-settings/skills?tab=marketplaces) in **Organization settings**.

**2. Find the catalog's row**

Find the row that shows **Catalog** under its name. Its **Sync** column reads **Managed by Anthropic**, or **Managed by** the partner's name for a partner catalog.

**3. Remove it from the organization**

Open the menu at the end of the row and select **Remove from organization**.

**4. Confirm**

In **Remove source**, select **Remove**.

To add the source back, go to [**Marketplaces**](https://claude.ai/admin-settings/skills?tab=marketplaces) in **Organization settings**, then:

* **On the Marketplaces tab of Plugins & skills**: select **Add**, then **Add marketplace**, then **Browse Anthropic sources**, and select **Add** next to the source
* **On the Marketplaces page**: select **Add marketplace**, then **Browse Anthropic sources**, and select **Add** next to the source

### Control what members add themselves

Members can add plugins of their own from **Add** on [their plugins](https://claude.ai/customize/plugins/yours): a marketplace by URL, an uploaded file, **Create a plugin**, or **Create with Claude**. The setting that lets members create skills also controls those options.

Go to [**Organization settings > Plugins & skills > Policy**](https://claude.ai/admin-settings/skills?tab=policy) and turn **User-created skills** on or off. When **User-created skills** is off, members can't upload or create skills, and the plugin options don't appear in their **Add** menu. If your organization settings list **Policy** as its own page instead, open **Policy** and turn **Members can create plugins** on or off.

> [!NOTE]
>
> On Enterprise, a member with [custom roles](https://support.claude.com/en/articles/13930452-manage-custom-roles-on-enterprise-plans) also needs the **Create skills** capability in at least one of those roles. To set it, go to [**Organization settings > Roles**](https://claude.ai/admin-settings/roles) and open a role's **Capabilities** tab. A role can't grant a capability that's off for the organization.

For the Claude Code command line, the counterpart is managed settings. [Restrict what users can install](https://code.claude.com/docs/en/plugins/org#restrict-what-users-can-install) in the Claude Code docs covers those keys.

### Restrict which marketplaces can be added

You can limit which Git repositories your organization's plugin marketplaces come from with an allowlist, a blocklist, or both. No list is set by default. After you set one, Claude checks each Git repository that someone adds as a marketplace in claude.ai, and refuses a repository the lists don't permit, except Anthropic-built marketplaces. A repository on both lists is refused.

> [!NOTE]
>
> In claude.ai, some things aren't checked against the lists, such as these:
>
> * **Anthropic-built marketplaces**: the ones listed under **Browse Anthropic sources**. To take one out of your organization, see [Remove one of Anthropic's sources](#remove-one-of-anthropic%E2%80%99s-sources)
> * **Marketplaces you already have**: a marketplace added before you set or changed the lists stays in place
> * **Uploaded plugins**: to stop members uploading plugins, turn off [**User-created skills** or **Members can create plugins**](#control-what-members-add-themselves), which also removes the other plugin options from their **Add** menu

To set the lists, go to [**Organization settings > Claude Code**](https://claude.ai/admin-settings/claude-code) as an Owner and add `strictKnownMarketplaces` (the allowlist), `blockedMarketplaces` (the blocklist), or both under **Managed settings**. For a GitHub repository, add an entry such as `{ "source": "github", "repo": "your-org/approved-plugins" }`.

If your Enterprise organization uses [group configurations](https://code.claude.com/docs/en/server-managed-settings#give-groups-different-settings), put the lists in every group configuration and in the catch-all.

> [!WARNING]
>
> Claude Code applies the same lists to its own marketplaces, including Anthropic's official one. A plugin that a member installed there from a marketplace the lists don't permit stops loading. To keep the official marketplace, see [Allow the official marketplace and your own](https://code.claude.com/docs/en/plugins/org#allow-the-official-marketplace-and-your-own) in the Claude Code docs.

If you set these keys in a settings file on a computer instead, they apply to Claude Code on that computer and not to claude.ai. To use both keys for the command line, see [Restrict what users can install](https://code.claude.com/docs/en/plugins/org#restrict-what-users-can-install) in the Claude Code docs.

When Claude refuses a marketplace, the person adding it sees one of these messages:

* **A member who adds one from [their plugins](https://claude.ai/customize/plugins/yours)**: **This marketplace isn't on your organization's approved list. Contact your administrator to get it approved.** or **Your organization has blocked this marketplace. Contact your administrator.**
* **You or another manager, when you use Sync from GitHub or Sync from GitLab in Organization settings**: a message that names the repository and the list that refused it

### Turn plugins and skills off for everyone

You can turn plugins and skills off for your whole organization. Turning them off changes what members get:

* **claude.ai**: members can't add or use plugins, and your organization's own skills are off as well. On **Customize > Plugins**, or **Plugins** if the sidebar shows that instead, members see a notice that Skills is turned off, such as **Skills must be enabled in order to use plugins.**
* **Cowork**: tasks on members' computers start without plugins, including plugins members added to Cowork themselves, and without the skills that sync from claude.ai
* **Code tab**: sessions in Claude Desktop start without the plugins and skills that sync from your organization and members' accounts. Plugins a member installed with Claude Code on their own computer still load.
* **Claude Code**: the command line stops loading the plugins it syncs from members' claude.ai accounts
* **Claude Science desktop app**: the app stops getting your organization's plugins and the skills from claude.ai, as [Organization skills](/docs/claude-science/admin-controls#organization-skills) in the Claude Science docs describes
* **Hooks**: when a plugin stops loading, its [hooks](https://code.claude.com/docs/en/hooks) stop running too, even for a plugin you set to **Required**

To stop only the sync into Claude Code, set `syncClaudeAiPlugins` to `false` in Claude Code managed settings instead. That stops the sync into the Claude Code command line and the **Code** tab of Claude Desktop, and leaves plugins on in claude.ai and Cowork. [Control which synced plugins load](https://code.claude.com/docs/en/plugins/loading#control-which-synced-plugins-load) in the Claude Code docs covers that setting.

> [!WARNING]
>
> When you turn plugins and skills off, Claude Desktop may remove the synced plugins and skills it saved on members' computers, along with any changes members made to them. Removal can include plugins your organization installs by default or requires, and plugins members installed or uploaded to their own accounts. When you turn plugins and skills back on, those plugins and skills download again, but the changes don't come back.

To turn plugins and skills off:

**1. Open Policy**

Go to [**Policy** in **Organization settings**](https://claude.ai/admin-settings/skills?tab=policy). If **Organization settings** lists **Plugins & skills** or **Skills**, **Policy** is a tab on that page. Otherwise, **Policy** is a page under **Library**.

**2. Turn off plugins and skills**

Turn off the switch for plugins and skills.

To turn plugins and skills back on, turn the switch back on in [**Policy** in **Organization settings**](https://claude.ai/admin-settings/skills?tab=policy).

### Let members share plugins with each other

Members can share a plugin they made with specific people without involving you. In [**Organization settings > Plugins & skills > Policy**](https://claude.ai/admin-settings/skills?tab=policy), **Skill sharing** controls whether members can share skills and plugins they made with specific people in your organization. On Enterprise, **Share with groups** lets them share with user groups as well, and it needs **Skill sharing** on too. If your organization settings list **Policy** as its own page instead, open **Policy**, where these switches are named **Members can share plugins with each other** and, on Enterprise, **Members can share plugins with groups**. [Share a plugin with specific people](/docs/plugins/share#share-a-plugin-with-specific-people) covers what members and recipients see.

On Enterprise, a member with [custom roles](https://support.claude.com/en/articles/13930452-manage-custom-roles-on-enterprise-plans) also needs these capabilities, which you set on each role's **Capabilities** tab in [**Organization settings > Roles**](https://claude.ai/admin-settings/roles):

* **To share with people**: **Share skills and plugins with org members**
* **To share with groups**: both **Share skills and plugins with org members** and **Share skills and plugins with groups**

### Stop sharing by a member who left

When someone leaves your organization, the items they shared keep working for the people they shared them with. The **Inventory** tab or the **Plugins** page shows a notice with the number of former members who still share items. To end that sharing:

**1. Open the review**

Go to the [**Inventory**](https://claude.ai/admin-settings/skills?tab=inventory) tab of **Plugins & skills**, or to the **Plugins** page, in **Organization settings**. Select **Review** in the notice.

**2. Stop sharing**

Select a person in the list of former members, then select **Stop sharing** for an item, or stop sharing all of that person's items at once.

**3. Confirm**

Confirm. Everyone the item is shared with loses access right away.

You can also open a former member's item from the **Inventory** tab or the **Plugins** page and select **Stop sharing** or **Delete** on its page.

### Review plugins that members publish

Members on Team and Enterprise plans can publish a plugin they made to your organization's library with **Publish to org** on the plugin's page. You decide whether that's allowed and whether each request waits for your approval. [Publish a plugin to your organization](/docs/plugins/share#publish-a-plugin-to-your-organization) covers the member's side.

#### Set the publishing policy

The **Publishing** setting decides whether members can publish to your organization and whether each request waits for review. Set it under [**Policy** in **Organization settings**](https://claude.ai/admin-settings/skills?tab=policy). Owners and Primary Owners can change it, and on Enterprise so can members whose custom role includes managing the organization's libraries. The same setting covers skills and plugins, and it has these values:

| Publishing | What members can do |
| :- | :- |
| **Requires review** | Submit a plugin for review. Nothing reaches other members until a reviewer approves the request. |
| **Open** | Publish without review. Where your organization scans what members publish, the plugin goes live after the security scan passes. |
| **Off** | Nothing. **Publish to org** doesn't appear for members, and requests that were already waiting are hidden until you turn publishing back on. |

If nobody in your organization has chosen a **Publishing** value, your plan's default applies:

* **Team**: **Open**
* **Enterprise**: **Requires review**, or **Open** for some organizations

#### Review a request

Under **Requires review**, nothing reaches other members until a reviewer approves the request. To approve or deny a request, you need to be an Owner or Primary Owner. On Enterprise, a member whose custom role includes managing the organization's libraries can review requests too.

Requests to publish wait under [**Requests** in **Organization settings**](https://claude.ai/admin-settings/skills?tab=requests). You can't review a request you submitted yourself. A pending request that looks similar to other items in your organization is tagged **Possible duplicate**, and its review page lists up to three similar items, each with a **Compare** link.

To review a request:

**1. Open the request**

Open the request to see what the member submitted.

**2. Approve or deny**

Select **Approve** or **Deny**. You can't select **Approve** while the request's security scan is pending, or when the scan failed or couldn't run.

**3. Set availability or give a reason**

If you approve, choose the plugin's availability, as [Set availability](#set-availability) describes.

If you deny, enter a reason, which the member sees on their plugin's page. A denial closes that request, and the member can revise the plugin and submit a new one.

A plugin that a member published appears on the **Inventory** tab with your organization's other plugins. You [set its availability](#set-availability) there, and you can delete it from its menu.

### Limit to user groups on Enterprise

On Enterprise plans, you can give a user group its own availability for a plugin. For example, one team gets a plugin installed by default while the rest of the organization doesn't see it.

User groups are the ones listed at **Organization settings > Groups**. They sync from your identity provider through SCIM, or you add one there with **Add group**. If your organization has no groups, the picker shows **No groups in this organization.**

To set availability for a group, you need to be an Owner or Primary Owner, or hold a custom role with **Libraries** set to **Can manage** and **Identity & Access** set to **Can view**. Then:

**1. Open Inventory or Plugins**

Go to the [**Inventory**](https://claude.ai/admin-settings/skills?tab=inventory) tab of **Plugins & skills**, or to the **Plugins** page, in **Organization settings**.

**2. Open the plugin's menu**

Open the menu at the end of the plugin's row. **Default access** is the availability for the whole organization.

**3. Select Group access**

Select **Group access…**.

**4. Choose the group and its availability**

Choose a group and the availability for it.

When a member falls under more than one setting for a plugin, these rules decide which one applies:

* **Group over organization**: the setting you choose for a group replaces the organization-wide setting for that group's members, even when the group's setting is stricter. A member who is only in a group set to **Not available** doesn't get a plugin that's **Required** organization-wide. You can also set a group to **Installed by default** or **Required** for a plugin that's **Not available** organization-wide
* **Several groups**: when a member is in several groups with different settings for a plugin, the most permissive setting applies, in this order: **Required**, **Installed by default**, **Available to install**, **Not available**

On a Team plan, which has no group setting, you can pilot a plugin with a few people before everyone gets it: with [**User-created skills** or **Members can create plugins**](#control-what-members-add-themselves) on, upload the plugin to your own account from [your plugins](https://claude.ai/customize/plugins/yours) with **Add > Upload plugin**. Then [share it with specific people](/docs/plugins/share#share-a-plugin-with-specific-people). When the pilot is done, add it for the organization and set its availability.

## Track usage in your organization

Members on Team and Enterprise plans see usage figures on a plugin's or skill's own page, as [how a plugin is used in your organization](/docs/plugins/overview#track-plugin-usage-in-your-organization) describes. The [**Inventory** tab or the **Plugins** page](https://claude.ai/admin-settings/skills?tab=inventory) in **Organization settings** adds one view across all of them. To find which items people use, read the **Users (30d)** column or sort by **Most users**:

* **Users (30d)**: the number of distinct people in your organization who used the item in the last 30 days. A dash means there's no data for the item, not that nobody used it
* **Most users**: a **Sort** option that puts the most-used items first

From the **Inventory** tab, an item's page also shows **Users (30d)** and **Activity (30d)**, the number of times the item was used in the last 30 days. These are the same figures members see when they open the item themselves.

## Related organization controls

You control connectors, Claude Code policy, monitoring, and directory submissions separately from plugin availability, and directory review is described with the submission pages:

* [Roll out a plugin to your whole organization](/docs/plugins/org-rollout): reach members in claude.ai and Cowork and developers in the Claude Code command line with one plugin
* [Manage Claude Code plugins for your organization](https://code.claude.com/docs/en/plugins/org): allowlist marketplaces, force-install plugins, and turn account sync on or off for the command line with managed settings
* [**Organization settings > Connectors**](https://claude.ai/admin-settings/connectors): choose which connectors members can add, including a plugin's bundled connectors
* [Monitoring](/docs/cowork/monitoring): export members' Cowork activity to your OpenTelemetry collector
* [Prepare for review](/docs/directory/publish#prepare-for-review): how Anthropic checks plugins listed in the directory, with automated validation and a security scan on every version, for when you're deciding whether to keep the directory as a source
* [Publish to the directory](/docs/directory/publish): submit a plugin for a public listing through the developer portal, which the **Directory** item in organization settings opens for members with permission to submit