# Plugin structure and testing
Source: https://claude.com/docs/plugins/build

Reference for the plugin folder: what each file is, the manifest fields every app reads, bundling an MCP connector with its skill, and testing on each app.

A plugin is a folder that packages skills, MCP connectors, commands, and agents, in any combination, so that people add them together. This page is the reference for that folder: what each file is and contains, the manifest fields every app reads, how an MCP connector and its skill fit together, and how to test the plugin on claude.ai, in Cowork, and in Claude Code.

[Build your first plugin](/docs/plugins/quickstart) walks you through making one end to end.

> [!NOTE]
>
> * If you want a plugin for your own use without writing files, see [Create a plugin with Claude](/docs/plugins/create-with-claude), which makes one from a conversation
> * If you're building for Claude Code only, see its [plugin authoring docs](https://code.claude.com/docs/en/plugins/create). Claude Code supports more component types than the other surfaces, and those docs are the full reference for anything Claude Code-only
> * If you're deciding which pieces your plugin needs, see [Decide what to include in your plugin](/docs/connectors/building/what-to-build)

## Lay out the plugin folder

A plugin folder has a manifest at `.claude-plugin/plugin.json` and any combination of component directories beside it.

### Folder layout

Put only the manifest inside `.claude-plugin/`. Everything else goes at the plugin's top level.

Select a file to see what it's for and a minimal example; components that only some apps load, such as agents and hooks, are listed after the explorer.

What goes in the plugin folder

This example plugin, `expense-reports`, has one of each file that chat, Cowork, and Claude Code all load, plus the README and license the directory requires. Select a file to read what it’s for and see a minimal example.

Plugin folder

expense-reports/

Selected file

The manifest identifies the plugin to every app and to Anthropic's directory. The directory accepts a plugin only with its manifest at `.claude-plugin/plugin.json`. To publish the plugin in Anthropic's directory you also need [a README and a license](/docs/plugins/pre-submission-checklist#readme-and-license); select those files in the tree to see what each needs.

Its `name` is the plugin's permanent identity: people install and refer to the plugin by this value, so make it specific to your product and never change it after release. Change `displayName` when you want a different label.

This manifest has the fields that every app and the directory read:

```json theme={null}
{
  "name": "expense-reports",
  "displayName": "Expense Reports",
  "version": "1.0.0",
  "description": "File, track, and approve expense reports from a conversation, using your finance system's connector and your company's approval rules.",
  "author": { "name": "Example Corp", "url": "https://example.com" },
  "license": "MIT"
}
```

A skill is a `SKILL.md` file in its own folder under `skills/`, and the folder name matches the skill's `name` field. Claude decides when to load the skill from its `description`, so write the description as the situations a user would be in. Skills load in chat, Cowork, and Claude Code.

This skill files an expense from a receipt:

```markdown theme={null}
---
name: file-expense
description: File an expense report. Use when the user mentions a receipt, reimbursement, or expense, or asks to submit spending for approval.
---

To file an expense:

1. Read the amount, date, merchant, and currency from the receipt.
2. Call the expenses connector's `create_report` tool with those fields.
3. Reply with the report number and its approval status.
```

A skill folder can hold [supporting files](/docs/skills/how-to#add-resources) that are too detailed for `SKILL.md`:

<ul>
  <li>`references/` for documentation Claude reads when needed</li>
  <li>`assets/` for templates, images, and data files</li>
  <li>`scripts/` for code</li>
</ul>

Mention each file in `SKILL.md` so Claude knows when to load it, for example "Pick the category from `references/categories.md`".

This reference file lists the expense categories:

```markdown theme={null}
# Expense categories

- Travel: flights, hotels, taxis, and mileage
- Meals: client meals and team events
- Software: subscriptions and licenses
```

A skill can include scripts in a `scripts/` folder next to `SKILL.md`.

In `SKILL.md`, refer to a script by its path under `${CLAUDE_SKILL_DIR}`, for example `python3 ${CLAUDE_SKILL_DIR}/scripts/total.py receipts.csv`. [Add scripts](/docs/skills/how-to#add-scripts) explains how each app resolves that path.

This script totals the amounts in a CSV file of receipts:

```python theme={null}
import csv
import sys

with open(sys.argv[1], newline="") as f:
    total = sum(float(row["amount"]) for row in csv.DictReader(f))
print(f"{total:.2f}")
```

A command is a single Markdown file under `commands/` with a `description` in its frontmatter. In Cowork and Claude Code, you run it by typing its name, here `/expense-reports:summarize`. In chat, a command loads as a skill, and Claude applies it when the task fits.

This command summarizes a month's expenses:

```markdown theme={null}
---
description: Summarize this month's expense reports
---

List this month's expense reports with their totals and approval status, then summarize them in three sentences.
```

`.mcp.json` at the plugin root references your remote MCP server by URL. On claude.ai and in Cowork, the entry is listed under **Connectors** on the plugin's page, where each user adds or connects it and signs in through your server's OAuth flow. Claude Code loads it with the plugin.

Don't put API keys or other secrets in this file, because every person who installs the plugin receives its files.

This one points at the expenses server:

```json theme={null}
{
  "mcpServers": {
    "expenses": {
      "type": "http",
      "url": "https://mcp.example.com/mcp"
    }
  }
}
```

A plugin loads without a README, but you need one to publish it: Anthropic's directory shows the README as the listing's description, and [validation](/docs/plugins/pre-submission-checklist#readme-and-license) blocks a submission that has none.

Write at least 40 words, not counting words inside code blocks, and say what the plugin does, how to use it, and what data it sends.

This README covers those three points:

```markdown theme={null}
# Expense Reports

File, track, and approve expense reports from a conversation with Claude.

## Use it

Attach a receipt and ask Claude to file it. Claude reads the amount, date,
and merchant, files the report through the Expense Reports connector, and
replies with the report number. Ask what's waiting on you to list the
reports that need your approval.

## Data

The plugin sends receipt details and report fields to your Example Corp
account through mcp.example.com. It stores nothing itself.
```

A plugin loads without a license, but you need one to publish it: Anthropic's directory doesn't list a plugin until it has a license, and [validation](/docs/plugins/pre-submission-checklist#readme-and-license) blocks a submission that has neither a `LICENSE` file nor a `license` field.

Add a `LICENSE` file to the plugin folder, or set `license` in `plugin.json`.

> [!NOTE]
>
> The explorer is the scaled-down set: the pieces that chat, Cowork, and Claude Code all load, plus the README and license that Anthropic's directory requires. For every other folder and field a plugin can contain, including the pieces only Claude Code loads, see [Plugin components](https://code.claude.com/docs/en/plugins/components) and the [manifest reference](https://code.claude.com/docs/en/plugins/manifest-reference) in the Claude Code docs.

### Check what each app loads

A plugin can carry more than the explorer shows, but not every Claude app uses all of them. Design for the narrowest app you care about:

* **Skills and commands** load everywhere. In chat, a command loads as a skill that Claude applies when it fits
* **A remote MCP server** in `.mcp.json` appears under **Connectors** on the plugin's page in chat and Cowork, and works once the person adds or connects it there; Claude Code connects to it directly
* **Agents and hooks** load in Cowork and Claude Code. Except in a conversation with the [unified Claude experience](https://support.claude.com/en/articles/16761823-claude-cowork-and-chat-are-one-claude), which combines chat and Cowork, chat ignores them without an error
* **A local MCP server**, one the app starts as a command, loads in Claude Code and in Cowork sessions that run on the person's computer; chat ignores it
* **A top-level `bin/` directory** stops claude.ai and Cowork from installing the plugin at all

[Plugin support by app](/docs/plugins/platform-support#compare-component-support-by-app) has the full table, including LSP servers, output styles, and `${user_config.*}` references, and compares where installs are stored and what an organization controls on each app.

### Start from an example

Anthropic's [knowledge-work-plugins](https://github.com/anthropics/knowledge-work-plugins) repository holds the role plugins listed in the directory, and each one is a working instance of this layout. The [productivity](https://github.com/anthropics/knowledge-work-plugins/tree/main/productivity) plugin is a compact one to read first. It has a short manifest, an `.mcp.json`, and four skills, with no build step. Most plugins need no build step either, because they're only Markdown and JSON.

Copy the example plugin's structure rather than its contents.

## Write the plugin

The examples in this section build a plugin named `expense-reports` for a fictional finance product whose MCP server is at `mcp.example.com`. If you plan to submit the plugin to Anthropic's directory, keep the [plugin pre-submission checklist](/docs/plugins/pre-submission-checklist) open while you write: the developer portal validates the manifest, README, license, and scripts when you submit, and building with those checks in mind means validation passes the first time.

### Write the manifest

Create `.claude-plugin/plugin.json` with the fields every surface and the directory read:

```json theme={null}
{
  "name": "expense-reports",
  "displayName": "Expense Reports",
  "version": "1.0.0",
  "description": "File, track, and approve expense reports from a conversation, using your finance system's connector and your company's approval rules.",
  "author": { "name": "Example Corp", "url": "https://example.com" },
  "license": "MIT"
}
```

* **`name`**: the plugin's permanent identity. People install and refer to it by this value, so use lowercase words joined by hyphens, make it specific to your product, and never change it after release. Change `displayName` when you want a different label
* **`version`**: the release number people see for the plugin. Raise it on every release
* **`description`**: what people read about the plugin before they install it
* **`license`**: give it here or as a `LICENSE` file. The directory requires one or the other, and a README of at least 40 words

If you have Claude Code installed, run `claude plugin validate ./expense-reports` from the folder's parent. It prints `✔ Validation passed` when the manifest and any component files parse, and names the field to fix when they don't. The [full manifest reference](https://code.claude.com/docs/en/plugins/manifest-reference) lists every optional field.

### Bundle an MCP connector with its skill

A plugin for your own product pairs an MCP server that gives Claude your product's tools with a skill that tells Claude when and how to use them. A connector alone leaves Claude to work out your workflow from tool names. The skill is where you put the sequence, the defaults, and what good output looks like.

Reference your server by URL in `.mcp.json` at the plugin root:

```json theme={null}
{
  "mcpServers": {
    "expenses": {
      "type": "http",
      "url": "https://mcp.example.com/mcp"
    }
  }
}
```

On claude.ai and in Cowork, that entry is listed under **Connectors** on the plugin's page, where the user [adds or connects it](/docs/plugins/overview#bundled-connectors) and signs in through your server's OAuth flow. On Team and Enterprise plans, an Owner adds the connector for the organization, and members then connect with their own account.

Don't put API keys or other secrets in this file, because every person who installs the plugin receives its files. If your server is already listed in the directory, use the same URL here, so that someone who has both your connector and your plugin sees one set of tools rather than two.

Then write the skill that uses it, at `skills/file-expense/SKILL.md`:

```markdown theme={null}
---
name: file-expense
description: File an expense report. Use when the user mentions a receipt, reimbursement, or expense, or asks to submit spending for approval.
---

To file an expense:

1. Ask for the receipt if the user hasn't attached one, and read the amount, date, merchant, and currency from it.
2. Call the expenses connector's `create_report` tool with those fields. Default the category from the merchant type; ask only if it's ambiguous.
3. If the amount is over the user's approval limit (check with `get_policy`), add their manager as approver before submitting.
4. Reply with the report number and its approval status. Don't paste the full API response.
```

Claude decides when to load the skill from the `description` line, so write it as the situations a user would be in, not as a summary of the file. [Create custom skills](/docs/skills/how-to) covers the frontmatter fields, resource files, scripts, and testing.

## Test the plugin on each surface

Test on each surface your users will use.

* **Claude Code**: run `claude --plugin-dir ./expense-reports` to start a session with the plugin loaded from your working copy. Your skills appear as `/expense-reports:file-expense`, and `/mcp` shows the server's connection state
* **claude.ai and Cowork**: upload the plugin to your own account, then check each component:
  1. Zip the plugin folder. The archive can hold the folder as its single top-level entry or the folder's contents directly. If the upload says `plugin.json must be at .claude-plugin/plugin.json at the zip root (or inside a single top-level directory)`, the manifest is nested more than one folder deep or the archive has other files beside the plugin folder.
  2. In claude.ai, go to [your plugins](https://claude.ai/customize/plugins/yours), select **Add > Upload plugin**, and select the zip. The plugin then appears on your own account.
  3. Open a chat and ask Claude which skills it has from plugins.
  4. Open the plugin from [your plugins](https://claude.ai/customize/plugins/yours) and add or connect the bundled connector under **Connectors**.
  5. If your plugin has agents, start a Cowork task to confirm they load.
* **A team testing together**: push the folder to a Git repository set up as a [marketplace](https://code.claude.com/docs/en/plugins/create-marketplace) instead, and have each tester add it from **Add > Add marketplace** on [their plugins](https://claude.ai/customize/plugins/yours) with the repository URL, so everyone installs the same copy

Loading the plugin shows that its parts appear. To measure whether its skills improve Claude's output, write eval cases and run [`claude plugin eval`](https://code.claude.com/docs/en/plugin-evals) in Claude Code, which grades the results and compares them against a run without the plugin. To test one skill by itself on any surface, see [Measure whether the skill improves the output](/docs/skills/how-to#measure-whether-the-skill-improves-the-output).

Before you submit the plugin to the directory, run `claude plugin validate ./expense-reports`, then select **Validate** in the [developer portal](https://claude.ai/directory/manage). The portal runs every validation check, and [Run the checks before you submit](/docs/plugins/pre-submission-checklist#run-the-checks-before-you-submit) explains each result.

When something is missing on one surface and present on another, check it against [Check what each app loads](#check-what-each-app-loads) before debugging. A local server that chat doesn't start is the surface behaving as designed.

## Add Claude Code-only components

Claude Code loads everything on this page and also supports components the other apps skip, such as language servers, executables in `bin/`, per-user configuration prompts, output styles, and dependencies between plugins. A plugin that includes them still installs on claude.ai and in Cowork, except that a top-level `bin/` directory stops claude.ai and Cowork from installing it at all. The Claude Code docs cover [each component](https://code.claude.com/docs/en/plugins/components) and [testing and debugging](https://code.claude.com/docs/en/plugins/create#test-and-debug) there.

## Next steps

Once the plugin works, you can distribute it through your organization, your own marketplace, or the directory:

* [Manage plugins for your organization](/docs/plugins/admin): on Team and Enterprise plans, an Owner can make the plugin available or installed by default for members
* [Create a marketplace](https://code.claude.com/docs/en/plugins/create-marketplace): list the plugin in a Git repository's `marketplace.json`, which anyone you give the URL to can add from **Add > Add marketplace** on [their plugins](https://claude.ai/customize/plugins/yours) or from the Claude Code command line
* [Publish to the directory](/docs/directory/publish): submit the plugin from the [developer portal](https://claude.ai/directory/manage) so people on Free, Pro, Max, Ultra, Team, and Enterprise plans can find and add it on claude.ai. On paid plans, they can also add it in Cowork and use it in Claude Code. Anyone on a paid plan can submit without applying to a partner program first; on Team and Enterprise, an Owner submits