# Create a plugin with Claude
Source: https://claude.com/docs/plugins/create-with-claude

Make a plugin for your own workflow from claude.ai or the desktop app without writing files: choose Create with Claude and answer Claude's questions.

A [plugin](/docs/plugins/overview) packages skills, commands, and connectors. You can make one for yourself in claude.ai or the Claude desktop app without writing files: from [your plugins](https://claude.ai/customize/plugins/yours), select **Add > Create with Claude**, describe what you need, and save the plugin Claude produces to your account.

A plugin you create this way is for you. It lives on your account, and on a Team or Enterprise plan you can [share it](/docs/plugins/share) with specific people or your whole organization from its page. It isn't a directory listing; if you later want that, see [Submit a plugin you created with Claude](#submit-a-plugin-you-created-with-claude) at the end of this page.

> [!NOTE]
>
> * If you'd rather write the files yourself, see [Plugin structure and testing](/docs/plugins/build)
> * If you want to make a plugin available to everyone in your organization, see [Publish a plugin to your organization](/docs/plugins/share#publish-a-plugin-to-your-organization)

To begin, [start a new plugin from the Add menu](#start-from-the-add-menu), [describe it to Claude and save it](#describe-and-save-the-plugin), then [review the plugin Claude made](#review-what-claude-made).

## Create the plugin with Claude's help

When you create a plugin with Claude, you start a conversation from the **Add** menu on [your plugins](https://claude.ai/customize/plugins/yours), describe the task you want the plugin to handle, and save the plugin that Claude produces.

### Start from the Add menu

To start a new plugin:

**1. Open the Add menu**

In claude.ai, go to [your plugins](https://claude.ai/customize/plugins/yours). In the desktop app, select **Customize** in the sidebar, then **Plugins**, or select **Plugins** if the sidebar shows that instead. Then select **Add**.

**2. Choose how to create it**

Choose one of these:

* **Create with Claude**: start a new conversation, or a new Cowork task in the desktop app, with a request to create a plugin already filled in for you to send. Choose this when you can describe the task you want the plugin to handle but don't want to write skill files
* **Create a plugin**: fill in a form with the plugin's name and what it helps with, then write its skills, commands, and connectors in an editor. Choose this when you already know what each piece should say

If neither item appears in the **Add** menu, plugin creation isn't available on your account. Your organization can turn it off, and so can your IT department's configuration of the desktop app. [Manage plugins for your organization](/docs/plugins/admin#control-what-members-add-themselves) covers the organization setting.

### Describe and save the plugin

After you choose **Create with Claude**, a conversation opens where you tell Claude what the plugin is for, and Claude assembles it as a `.plugin` file that you save to your account:

**1. Describe what the plugin is for**

Tell Claude the job the plugin should help with, in the same words you'd use to explain it to a colleague: the task, when it comes up, and what a good result looks like.

**2. Answer Claude's questions**

Answer Claude's follow-up questions, such as which of your connectors the plugin should use. You can change any of it later.

**3. Save the plugin Claude assembles**

Claude writes the skills and commands, includes the connectors you chose, and shows the result as a file card in the conversation. Select **Save plugin** on that card to add it to your account. It's then listed in [your plugins](https://claude.ai/customize/plugins/yours).

### Review what Claude made

Check the plugin before you rely on it:

**1. Open the plugin**

Go to [your plugins](https://claude.ai/customize/plugins/yours) and select the new plugin.

**2. Read what it contains**

Read the skills, commands, and connectors it contains.

**3. Sign in to its connectors**

Sign in to any bundled connector from the plugin's page.

**4. Try it on a real request**

Start a chat, or a Cowork task in the desktop app, with the kind of request the plugin is for, and check that Claude follows the plugin's skills.

## Use, disable, or remove your plugin

The plugin is on your account for the organization you created it in, so it's available in your chats, in Cowork, and in Claude Code as a synced plugin.

Open the plugin from [your plugins](https://claude.ai/customize/plugins/yours) to disable or remove it:

* **Disable it**: turn off the plugin's toggle, or select **Disable** in its menu, whichever the page shows
* **Remove it**: open its menu and select **Remove** or **Delete**, whichever the menu shows, to delete it from your account

To give the plugin to other people in your organization, see [Share a plugin with teammates](/docs/plugins/share). It covers sharing with specific people and publishing to your organization's library, both on Team and Enterprise plans.

## Submit a plugin you created with Claude

Anthropic's directory reads plugins from a GitHub repository, so a plugin that lives only on your account can't be submitted as it is. If you decide you want it listed, get its files from the same conversation and go through the normal submission route:

**1. Ask Claude for the plugin as a folder**

In the conversation where Claude made the plugin, ask for it "as a plugin folder I can push to GitHub for the directory", download the zip Claude produces, and check that it has `.claude-plugin/plugin.json`, the `skills/` folder, a `README.md`, and a `LICENSE`.

**2. Check the manifest and README**

Unzip the folder and compare `plugin.json` with [Write the manifest](/docs/plugins/build#write-the-manifest). Claude may include fields the manifest doesn't use and leaves placeholders such as your name for you to fill in. If you have Claude Code installed, run `claude plugin validate` on the folder, as [Check the plugin on your machine](/docs/plugins/pre-submission-checklist#check-the-plugin-on-your-machine-optional) describes.

**3. Push and submit**

Push the folder to a public GitHub repository, then follow [Submit a plugin](/docs/plugins/submit).

## Next steps

* [Plugins](/docs/plugins/overview#manage-installed-plugins): turn off, remove, or update plugins on your account
* [Plugin feature support across platforms](/docs/plugins/platform-support): check which of the plugin's components work in chat, Cowork, and Claude Code
* [Share a plugin with teammates](/docs/plugins/share): give the plugin to specific people or your organization