# Roll out a plugin to your whole organization
Source: https://claude.com/docs/plugins/org-rollout

Get your organization's plugin to members in claude.ai and Cowork and to developers in Claude Code by using organization settings and managed settings together.

You can get your organization's own plugin to every member two ways, and each reaches different people:

* **Organization settings on claude.ai**: members get the plugin on their accounts, where chat and Cowork use it. Plugins you add this way stay private to your organization
* **Claude Code managed settings**: Claude Code installs the plugin on developers' machines

This page is for the person rolling out a plugin their organization built, on a Team or Enterprise plan.

> [!NOTE]
>
> * If you want to list a plugin publicly, see [Publish to the directory](/docs/directory/publish)
> * If you haven't built the plugin yet, see [Build your first plugin](/docs/plugins/quickstart) and [Plugin structure and testing](/docs/plugins/build)

## Choose a rollout route

The table compares organization settings on claude.ai with Claude Code managed settings on who receives the plugin and what each route asks of you.

| | Organization settings on claude.ai | Claude Code managed settings |
| :- | :- | :- |
| Who receives the plugin | Members, on their claude.ai account: in chat, in Cowork, and in Claude Code sessions that sync from that account | Claude Code on every machine that receives the settings |
| Where you set it up | [**Organization settings > Plugins & skills**](https://claude.ai/admin-settings/skills?tab=inventory), or **Plugins** if your organization settings list **Policy** as its own page | Server-managed settings, an MDM policy, or a `managed-settings.json` file |
| What you set | An availability for each plugin, such as **Installed by default** or **Required** | `extraKnownMarketplaces` to register your marketplace and `enabledPlugins` to install plugins from it |
| Access to your repository | Members need none. Organization sync reads the repository through your organization's GitHub or GitLab connection. | Each machine fetches the marketplace itself. For a private Git repository, it uses the Git credentials already on that machine. |
| Which components load | Depends on the surface. See [Plugin feature support across platforms](/docs/plugins/platform-support). | Every component |
| Full setup steps | [Manage plugins for your organization](/docs/plugins/admin) | [Manage Claude Code plugins for your organization](https://code.claude.com/docs/en/plugins/org) in the Claude Code docs |

A plugin on a member's account reaches Claude Code as a synced plugin in Cowork and in terminal sessions where the member signs in with their claude.ai account on Claude Code v2.1.273 or later. [Plugins synced from claude.ai](https://code.claude.com/docs/en/plugins/loading#synced-plugins) has the sign-in and timing rules. For developers whose terminal sessions don't sync from a claude.ai account, use managed settings.

## Roll out through both routes

Use both routes when the plugin is for people in chat and Cowork and also for developers whose Claude Code sessions don't sync from a claude.ai account.

**1. Lay out the repository as a marketplace**

Put the plugin in a Git repository with a `.claude-plugin/marketplace.json` that lists it. You use the same repository for both routes. [Create a marketplace](https://code.claude.com/docs/en/plugins/create-marketplace) in the Claude Code docs covers the format.

**2. Check the repository against the organization sync rules**

Organization sync is stricter than Claude Code about the repository's visibility and about which plugin source types it accepts, and it rejects a plugin with a top-level `bin/` directory. Check [the plugin sources that organization sync accepts](/docs/plugins/org-sync#plugin-sources-that-organization-sync-accepts) before you continue.

**3. Sync the repository from organization settings**

In [**Organization settings > Plugins & skills**](https://claude.ai/admin-settings/skills?tab=inventory), add the repository as [Add your own plugins](/docs/plugins/admin#add-your-own-plugins) describes, then [set each plugin's availability](/docs/plugins/admin#set-availability). If your organization settings list **Policy** as its own page, do both from **Plugins** instead.

**4. Register the same marketplace in managed settings**

Set `extraKnownMarketplaces` and `enabledPlugins` as [Pre-install and require plugins](https://code.claude.com/docs/en/plugins/org#pre-install-and-require-plugins) describes. To limit developers to your marketplace, see [Restrict what users can install](https://code.claude.com/docs/en/plugins/org#restrict-what-users-can-install).

**5. Confirm on each surface**

* **In claude.ai**: as a member, open [**Customize > Plugins**](https://claude.ai/customize/plugins) and check that the plugin appears there. If the sidebar shows **Plugins** instead, open **Plugins**.
* **On a developer's machine**: start Claude Code and run `/plugin`, which lists the marketplace and the plugin

### If a developer has the plugin from both routes

A developer can end up with the plugin from both routes. Claude Code loads one plugin per name. It loads the copy that managed settings install and reports the synced copy as not loaded, as [Name conflicts](https://code.claude.com/docs/en/plugins/loading#name-conflicts) describes.

## Build one repository for both audiences

One plugin folder can serve both audiences, because each surface skips the components it doesn't load. Check each component you include against [Plugin feature support across platforms](/docs/plugins/platform-support) before you promise a behavior to people who only use chat.

## Update a plugin you've rolled out

You release an update by pushing to the repository. How the update reaches people depends on the route.

### Update through organization settings

Organization sync reads the repository's default branch, and members get the new version after the marketplace syncs. It syncs when an Owner selects **Re-sync** or, with **Sync automatically** on, when someone pushes to the default branch. Nothing syncs on a schedule. Tags aren't read, so a tag by itself releases nothing.

**Re-sync** syncs the marketplace now, so members get the version on the default branch without waiting for a push. To re-sync:

**1. Open your marketplaces**

Go to [**Organization settings > Plugins & skills > Marketplaces**](https://claude.ai/admin-settings/skills?tab=marketplaces). If your organization settings list **Policy** as its own page, open **Marketplaces** instead.

**2. Re-sync the marketplace**

Open the menu in the marketplace's row and select **Re-sync**, or **Check for updates** if the menu shows that instead.

**3. Retry if you synced recently**

If you see **You synced recently**, wait the number of seconds the message gives, then select **Re-sync** or **Check for updates** again.

### Update through managed settings

Claude Code refreshes a marketplace and updates the plugins installed from it when auto-update is on for that marketplace. [Set update policy](https://code.claude.com/docs/en/plugins/org#set-update-policy) covers turning it on for your fleet.

If your `plugin.json` sets `version`, raise it with every release, because Claude Code compares it to decide whether an installed plugin has an update.

## Next steps

* [Sync your organization's plugins from a repository](/docs/plugins/org-sync): check your repository and plugin sources against the rules organization sync enforces
* [Manage plugins for your organization](/docs/plugins/admin): set availability for everyone or for user groups, and control what members can add themselves
* [Manage Claude Code plugins for your organization](https://code.claude.com/docs/en/plugins/org): set the managed-settings keys and deliver them to developers' machines