# Sync your organization's plugins from a repository
Source: https://claude.com/docs/plugins/org-sync

Distribute your organization's plugins from a GitHub or GitLab repository through organization settings, including repository requirements and GitLab setup.

You can distribute your organization's own plugins by syncing a Git repository that holds them to [**Plugins & skills** or **Plugins**](https://claude.ai/admin-settings/skills?tab=inventory) in **Organization settings**. Members then find those plugins, with the availability you set, under [**Customize > Plugins**](https://claude.ai/customize/plugins). Where a member's sidebar shows **Plugins** in place of **Customize**, they find them under **Plugins**.

This page is for the Owner who adds the repository and for the engineer who maintains it. It covers the requirements the repository and its plugin entries must meet for the sync to accept them.

> [!NOTE]
>
> * If you're choosing who gets each plugin once the repository syncs, see [Manage plugins for your organization](/docs/plugins/admin#set-availability)
> * If you're writing the `marketplace.json` file, see [Create a marketplace](https://code.claude.com/docs/en/plugins/create-marketplace) in the Claude Code docs

To get started, check [how organization sync gets access to your repository](#give-organization-sync-access-to-your-repository) for your Git host, then check your `marketplace.json` against [the plugin sources that organization sync accepts](#plugin-sources-that-organization-sync-accepts).

## Give organization sync access to your repository

Members don't need access to the repository themselves, and their Git credentials aren't involved. Organization sync reads the marketplace repository's default branch through your organization's GitHub or GitLab connection on claude.ai, whichever matches the repository's host:

* **github.com**: the Claude GitHub App, which you install during [Sync a marketplace from github.com](#sync-a-marketplace-from-github-com)
* **Your GitHub Enterprise Server host**: your organization's [GitHub Enterprise App](https://code.claude.com/docs/en/github-enterprise-server#admin-setup)
* **gitlab.com or your self-managed GitLab instance**: the access token in your organization's [GitLab configuration](#sync-a-gitlab-hosted-marketplace) for that host

### Sync a marketplace from github.com

When you sync a marketplace from github.com, organization sync reads the repository through the Claude GitHub App, and you choose the availability its plugins start with as you add it. To sync a marketplace from a private or internal repository on github.com:

**1. Open Plugins & skills or Plugins**

Go to [**Plugins & skills** or **Plugins**](https://claude.ai/admin-settings/skills?tab=inventory) in **Organization settings**.

**2. Select Sync from GitHub**

* **On the Plugins & skills page**: select **Add**, then **Sync from GitHub**
* **On the Plugins page**: select **Add plugins**, then **Sync from GitHub**

**3. Connect to GitHub**

If the dialog shows **Connect to GitHub**, select it and authorize. GitHub returns you to the dialog.

**4. Choose the repository**

Search for the repository or enter it as `owner/repo`. The list shows private and internal repositories.

**5. Install the Claude GitHub App if needed**

If the repository isn't in the list, select the **Install the Claude GitHub App** link at the bottom of the list, or the install button there if the list has no repositories. Grant the app access to the repository on GitHub and return to the dialog.

**6. Turn on automatic sync**

Make sure **Sync automatically** is on, so that the marketplace syncs each time someone pushes to the default branch. Claude creates the webhook on the repository for you.

**7. Choose the default access**

Choose the **Default access** for the plugins in this marketplace.

**8. Create the marketplace**

Select **Create**.

The marketplace's page opens, and **Last synced** shows **Syncing...** until the first sync finishes. If the dialog says **The Claude GitHub App is not installed on** the repository, grant the Claude GitHub App access to the repository on GitHub and try again.

To turn on automatic sync later, open the marketplace from [**Marketplaces**](https://claude.ai/admin-settings/skills?tab=marketplaces) in **Organization settings** and turn on **Sync automatically**. If it shows **No webhook yet**, select **Configure webhook**, then **Enable webhook**.

### Sync a GitLab-hosted marketplace

Syncing a marketplace from GitLab needs a GitLab configuration for the host first, which holds the access token that organization sync reads the repository with.

Before you add the configuration, create the access token in GitLab. A personal, group, or project access token works if it can read the marketplace project and any plugin source projects on the same host. Give it the permissions for what you want Claude to do:

* **Sync the marketplace**: the `read_api` scope on a legacy token, or **Project: Read**, **Branch: Read**, and **Repository: Read** on a fine-grained token, with at least the Reporter role for either
* **Create the webhook for automatic sync as well**: the `api` scope on a legacy token, or **Webhook: Create and Delete** added to a fine-grained token, with the Maintainer role for either

With a token that can't create webhooks, you can still use automatic sync. It starts after the marketplace's webhook is added in GitLab. For the steps, see [Finish the webhook in GitLab](#finish-the-webhook-in-gitlab).

To sync a marketplace from gitlab.com or a self-managed GitLab instance, follow these steps:

**1. Add a GitLab configuration**

As an [Owner](https://code.claude.com/docs/en/server-managed-settings#access-control), add a GitLab configuration for that host at [**Organization settings > Git providers**](https://claude.ai/admin-settings/source-control#gitlab). GitLab configurations are in public beta and apply only to plugin marketplace sync.

**2. Sync from GitLab**

Go to [**Plugins & skills** or **Plugins**](https://claude.ai/admin-settings/skills?tab=inventory) in **Organization settings**, then:

* **On the Plugins & skills page**: select **Add**, then **Sync from GitLab**
* **On the Plugins page**: select **Add plugins**, then **Sync from GitLab**

When you add it, enter the project's HTTPS URL, such as `https://gitlab.example.com/platform/claude-plugins`.

Organization sync reads the project's default branch. If you turn on **Sync automatically**, only pushes to the default branch start a sync.

#### Finish the webhook in GitLab

If the access token can't create the webhook, Claude shows **Finish webhook setup in GitLab** with a webhook URL and a token to add in your GitLab project under **Settings > Webhooks**.

> [!NOTE]
>
> Claude shows the token once. Copy it into GitLab before you close the dialog.

The dialog names the GitLab field the token goes in:

* **Secret token**: paste the token into **Secret token** in GitLab
* **Signing token**: select **Generate signing token** in GitLab, then replace the generated value with the token from Claude

Turn on **Push events** for the webhook and save it. The marketplace then syncs when someone pushes to the default branch.

If you lose the token, replace the webhook to get a new one. The old token stops working. To replace the webhook, follow these steps:

**1. Open the webhook settings**

Open the marketplace from [**Marketplaces**](https://claude.ai/admin-settings/skills?tab=marketplaces) in **Organization settings** and select **Configure webhook** beside **Sync automatically**.

**2. Remove the webhook**

Select **Remove webhook**. The dialog closes.

**3. Turn the webhook on again**

Select **Configure webhook** again, then **Enable webhook**. The dialog shows a new token.

**4. Replace the webhook in GitLab**

In your GitLab project, go to **Settings > Webhooks**, delete the old webhook, and add a new one with the URL and token from the dialog.

## Plugin sources that organization sync accepts

The repository you sync is a [plugin marketplace](https://code.claude.com/docs/en/plugins/create-marketplace): it has a `.claude-plugin/marketplace.json` file that lists your plugins and the location of each one. On a [Team or Enterprise plan](https://claude.com/pricing), organization sync applies these rules to the marketplace repository and to each plugin source the marketplace lists:

* **Marketplace repository**: on github.com and gitlab.com, the marketplace repository must be private or internal
* **Plugin source types**: each plugin source must be of type `github`, `url`, or `git-subdir`, or a [relative path](https://code.claude.com/docs/en/plugins/marketplace-reference#relative-path-plugin-source) that starts with `./`. If you list a plugin by bare name under `metadata.pluginRoot`, organization sync rejects it as an unsupported source. Write the path out instead, such as `./plugins/deploy-tools`
* **Private plugin sources**: a plugin source can be private when it's one of the following:
  * A github.com source that shares the marketplace repository's owner. If that owner is a personal GitHub account and you add the marketplace on or after December 10, 2026, the source must also be in the marketplace repository itself
  * A source on your organization's GitHub Enterprise host with the GitHub Enterprise App installed on the repository
  * A `url` or `git-subdir` source on the same GitLab host as the marketplace repository. On gitlab.com, the source must also be under the same top-level group or user namespace as the marketplace repository
* **Public plugin sources**: any other plugin source must be a public repository on github.com, gitlab.com, or bitbucket.org, which organization sync fetches without credentials. Organization sync rejects plugin sources on hosts these rules don't cover

To include private plugins, place the plugin folders inside the marketplace repository and reference them with a relative path. Organization sync packages each plugin during distribution, so members never need access to a separate source repository. For example, this `marketplace.json` plugin entry references a plugin you committed at `plugins/deploy-tools` in the marketplace repository:

```json theme={null}
{
  "name": "deploy-tools",
  "source": "./plugins/deploy-tools"
}
```

### Keep executables out of the top-level bin directory

Don't include a top-level `bin/` directory in any plugin you distribute through organization settings. By default, claude.ai rejects a plugin that has one, whether the plugin arrives by marketplace sync or by direct upload to [**Plugins & skills** or **Plugins**](https://claude.ai/admin-settings/skills?tab=inventory) in **Organization settings**. The error message starts with `Plugin contains a top-level bin/ directory`. On marketplace sync, organization sync rejects that plugin and syncs the rest of the marketplace.

Keep executables in another directory, such as `scripts/`, and reference them as `${CLAUDE_PLUGIN_ROOT}/scripts/<name>` from your [skills, hooks, or MCP server configs](https://code.claude.com/docs/en/plugins/manifest-reference#environment-variables).

## Next steps

* [Manage plugins for your organization](/docs/plugins/admin#set-availability): set each synced plugin to available, installed by default, or required
* [Roll out a plugin to your whole organization](/docs/plugins/org-rollout): reach members in claude.ai and Cowork and developers in the Claude Code command line with one plugin
* [Create a marketplace](https://code.claude.com/docs/en/plugins/create-marketplace) in the Claude Code docs: write the `marketplace.json` file that lists your plugins