# Plugins
Source: https://claude.com/docs/plugins/overview

Add plugins to Claude: what a plugin adds, where to find and install one, and where it's available across chat, Cowork, and Claude Code.

A plugin packages [skills](/docs/skills/overview), [MCP connectors](/docs/connectors/getting-started), and [commands and agents](#compare-what-each-plugin-component-adds) so you can add them to Claude as one unit. You add plugins from [**Plugins**](https://claude.ai/customize/plugins) in claude.ai or the Claude desktop app, or from **Customize > Plugins** if your sidebar shows **Customize**. Each plugin is saved to your account, so it's also available in Cowork and Claude Code without installing it again.

This page is for people using plugins in claude.ai, the Claude desktop app, and Cowork.

> [!NOTE]
>
> * If you want to build a plugin or submit one to the directory, see [Plugin structure and testing](/docs/plugins/build) and [Publish to the directory](/docs/directory/publish)
> * If you install and manage plugins from the Claude Code command line, see [Install plugins](https://code.claude.com/docs/en/plugins/install) in the Claude Code docs
> * If you have a `.mcpb` file to install into the Claude desktop app, see [Install a local connector in the desktop app](/docs/connectors/custom/add-unlisted#install-a-local-connector-in-the-desktop-app)

To get started, [find and add a plugin](#find-and-add-a-plugin), then see [how to use it in each app](#use-a-plugin) and [where it becomes available on your account](#find-the-plugin-in-each-app).

## Install a plugin

Every way of adding a plugin to your account starts from [the plugins page](https://claude.ai/customize/plugins) in claude.ai. In the desktop app, if the sidebar shows **Plugins**, select it. If it shows **Customize**, select [**Customize**](https://claude.ai/customize), then **Plugins**. The plugins you've added are listed in [your plugins](https://claude.ai/customize/plugins/yours).

### Before you add a plugin

A plugin's skills and commands are instructions Claude follows, and its connectors reach outside services with the account you connect. Some parts of a plugin also run code:

* **Agents and hooks**: can run commands on your computer when Claude Code runs there, and in Cowork sessions on your computer. Chat skips agents and hooks, except in a conversation with the [unified Claude experience](https://support.claude.com/en/articles/16761823-claude-cowork-and-chat-are-one-claude), which combines chat and Cowork
* **A local connector**: runs a program on a machine, such as your computer or one in the cloud, rather than reaching a service over the internet. The plugin's page marks it **Runs in each session** or lists it apart from the plugin's other connectors
* **A mod**: code that runs inside Claude Code and can change what it does and shows. See [Decide whether to trust a mod](https://code.claude.com/docs/en/plugins/mods/overview#decide-whether-to-trust-a-mod)

Anthropic checks plugins listed in the directory: every version gets automated validation and a security scan, as [Prepare for review](/docs/directory/publish#prepare-for-review) describes. Those checks don't cover a plugin you add from a marketplace URL or upload yourself, so add those only from sources you trust.

On [Team and Enterprise plans](https://claude.com/pricing), an Owner controls which sources members see and whether they can add their own, as [Manage plugins for your organization](/docs/plugins/admin) covers.

### Find and add a plugin

On [the plugins page](https://claude.ai/customize/plugins), you can add a plugin that's listed there, add a marketplace of plugins with **Add > Add marketplace**, or upload a plugin with **Add > Upload plugin**:

* **A plugin listed on the page**: the plugins available to you come from Anthropic's default marketplaces, the directory, and any your organization provides. Select one to read what it contains, then select **Add**. The directory's plugins appear on Free, Pro, Max, Ultra, Team, and Enterprise plans. On Team and Enterprise plans, an Owner chooses which Anthropic sources the organization includes, so you see the directory only if your organization keeps it
* **Add > Add marketplace**: add a [plugin marketplace](https://code.claude.com/docs/en/plugins/create-marketplace), a Git repository that contains plugins, so its plugins appear alongside the others. Enter a repository URL such as `https://github.com/your-org/your-plugins` or the `owner/repo` shorthand for GitHub. For a marketplace you add yourself, GitHub and GitHub Enterprise repositories work, and so do public GitLab and Bitbucket repositories. To add a private GitHub repository, connect your GitHub account when the dialog asks and give the Claude GitHub App access to the repository. If access is missing, the dialog says so and shows **Connect GitHub** or **Install the Claude GitHub App**. Plugins your organization distributes from its own repositories come through [organization settings](/docs/plugins/admin#add-your-own-plugins) instead
* **Add > Upload plugin**: upload a plugin you have as a folder on your computer, as a `.zip` or `.plugin` file. Zip either the plugin folder itself or its contents; both work as long as the archive holds one `.claude-plugin/plugin.json`

[Plugin feature support across platforms](/docs/plugins/platform-support#compare-installation-sync-and-admin-controls) lists the size and count limits.

### Upload a plugin file

If you have a plugin as a file, such as one that someone sent you, you can upload it. Choose only plugins from [sources you trust](#before-you-add-a-plugin), then follow these steps:

1. Open [the plugins page](https://claude.ai/customize/plugins). You can also get there in one of these ways, depending on what you see in Claude:
   * Select **Plugins** in the sidebar.
   * Go to **Settings > Plugins**, scroll to the bottom, and select **Find and add more plugins**. If you have no plugins yet, select the **Plugins** link there instead.
   * If your sidebar shows **Customize**, select it, then **Plugins**.
2. Select **Add** (or **New**), then **Upload plugin**. On Team and Enterprise plans, if the menu doesn't show **Upload plugin**, ask an Owner whether members can add their own plugins.
3. Choose your `.zip` or `.plugin` file, then select **Upload**. The plugin then appears in your list of plugins.

### Find the plugin in each app

After you install a plugin, it's recorded on your account for the organization you're in, and you can use its components wherever you use that account:

* **Chat on the web, desktop, and mobile**: its skills, commands, and connectors are available in your conversations
* **Cowork**: its skills, commands, agents, and connectors load into your tasks the next time you start one
* **Claude Code**: it downloads as a synced plugin the next time you start a session signed in to the same account. Run `/reload-plugins` in that session to load it, or start Claude Code again. Plugins you install from the Claude Code command line aren't added to your claude.ai account

### Bundled connectors

On Free, Pro, Max, and Ultra plans, Claude may connect a plugin's connector when you add the plugin, or ask you to sign in to it. On Team and Enterprise plans, an Owner adds a plugin's connectors for the organization. To see the connectors a plugin includes, open the plugin from [your plugins](https://claude.ai/customize/plugins/yours) and look under **Connectors**. A connector can show states such as these:

* **Connected**: the connector is already connected on your account, so there's nothing more to do
* **Not connected** or **Not added**: you haven't connected the connector, or it isn't on your account yet. Add or connect it from the plugin's page. On Team and Enterprise plans, an Owner adds the connector for the organization. If you can't add it yourself, ask an Owner to add it, then connect it with your own account

The plugin's skills load whether or not you connect anything. A skill that uses a connector's service can't reach that service until the connector shows **Connected**. To disconnect one and keep the plugin, see [Manage installed plugins](#manage-installed-plugins).

The service a connector reaches is run by its provider, which may require its own account or paid plan.

A bundled local connector runs a program on a machine, such as your computer or one in the cloud, rather than reaching a service over the internet. It works in Claude Code and in a Cowork session that runs on your computer in the desktop app, not in chat. On the plugin's page, it's marked **Runs in each session** or listed apart from the plugin's other connectors.

### Plugins your organization installs or requires

On Team and Enterprise plans, your organization can install a plugin for you as installed by default or as required:

* **Installed by default**: the plugin is already in [your plugins](https://claude.ai/customize/plugins/yours) without you adding it, and you can turn it off
* **Required**: the plugin is installed and always on, and you can't turn it off or remove it

[Manage plugins for your organization](/docs/plugins/admin) covers those controls.

## Use a plugin

After you add a plugin, you use its skills and commands from the message box. To see the skills, commands, connectors, and agents a plugin contains, open it from [your plugins](https://claude.ai/customize/plugins/yours). Its page lists them by kind.

You can run a plugin's skill or command in chat, Cowork, and Claude Code:

* **Chat in claude.ai or the desktop app**: describe the task, and Claude loads the plugin's skill when the task matches it. To pick one yourself:

  1. Type `/` in the message box. The menu lists your skills with the name of the plugin each one came from.
  2. Type the plugin's name, or `plugin-name:skill-name`, to narrow the list.
  3. Select the skill.

  A plugin's commands appear in the same menu as skills.
* **Cowork**: type `/plugin-name:command` to run a command, or describe the task and let Claude load the matching skill. Cowork also runs the plugin's agents
* **Claude Code**: type `/plugin-name:skill-name`. [Install and manage plugins](https://code.claude.com/docs/en/plugins/install) in the Claude Code docs covers the command line

If a skill or command uses one of the plugin's connectors, connect it first, as [Bundled connectors](#bundled-connectors) describes.

After you add a plugin, try it on a real task. If it doesn't help, remove it, as [Manage installed plugins](#manage-installed-plugins) describes.

## Compare what each plugin component adds

A plugin can contain skills, commands, MCP connectors, and agents. Chat, Cowork, and Claude Code each load the components they support and skip the others, so one plugin can do more in Cowork than in a chat conversation.

| Component | What it adds for you | Where it works |
| :- | :- | :- |
| Skills | Instructions Claude follows when a task matches, such as your team's process for a weekly report | Chat, Cowork, Claude Code |
| Commands | Named actions. In Cowork and Claude Code you run one by typing `/plugin-name:command`. In chat a command loads as a skill. | Chat, Cowork, Claude Code |
| MCP connectors | Access to an external tool or data source. You add or connect each one under **Connectors** on the plugin's page. | Chat, Cowork, Claude Code |
| Agents | Specialists Claude can delegate part of a task to | Cowork, Claude Code. Chat skips them except in a conversation with the [unified Claude experience](https://support.claude.com/en/articles/16761823-claude-cowork-and-chat-are-one-claude). |

[Plugin feature support across platforms](/docs/plugins/platform-support) lists every component by app.

## Manage installed plugins

After you install a plugin, you can turn it off, remove it, disconnect its connectors, or update it from [your plugins](https://claude.ai/customize/plugins/yours). You can also open that list from **Settings > Plugins**, or from **Customize > Plugins** if your sidebar shows **Customize**. Plugins that other people share with you are listed there too.

* **Turn off a plugin**: open the plugin and turn off its toggle. If its page has no toggle, turn the plugin off from its menu. On a page with no toggle, a plugin you added yourself from a marketplace or the directory can't be turned off from its menu. Remove it instead, and [add it again](#find-and-add-a-plugin) when you want it back. To turn a plugin back on, open it and turn it on again
* **Remove a plugin**: remove it from your account from its menu:
  1. Open the plugin.
  2. Open its menu.
  3. Select **Remove**.
* **Ask Claude to change a plugin**: open the plugin and its menu, and select **Edit with Claude** if the menu shows it. A conversation opens with a prompt about changing that plugin. **Edit with Claude** doesn't appear for plugins from your organization's own marketplaces
* **Remove a marketplace**: removing a marketplace you added also uninstalls the plugins you installed from it. You can't remove a marketplace whose menu says **Managed by your administrator**. To remove one of the others, follow these steps:
  1. Go to [the plugins page](https://claude.ai/customize/plugins) and select **Add**, then **Manage marketplaces**.
  2. Open the menu beside the marketplace and select **Remove**.
  3. In the **Remove marketplace?** dialog, which lists any plugins that go with the marketplace, select **Remove**. To get the marketplace back, [add it again](#find-and-add-a-plugin), then add the plugins you want.
* **Disconnect a bundled connector**: find it under **Connectors** on the plugin's page and disconnect it. The plugin stays installed
* **Use a plugin someone shared with you**: a plugin that another member of your organization shares with you appears in your list of plugins. If it's turned off, open it and turn it on. [What the people you share with get](/docs/plugins/share#what-the-people-you-share-with-get) covers which shares stay off until you turn them on and which can arrive turned on. The plugin stays in your list for as long as that person shares it. To share one of your own, see [Share a plugin with specific people](/docs/plugins/share#share-a-plugin-with-specific-people)
* **Get updates**: plugins from a marketplace or the directory update from their source. After a new version syncs from the source, you get it on your account automatically, with nothing to accept. If an update to one of the [Claude Science plugins](/docs/claude-science-in-claude/connectors-and-skills#what-each-plugin-covers) adds a website, you still get the update, but the new site may not work until it's [allowed](/docs/claude-science-in-claude/connectors-and-skills#allow-a-new-site-from-a-plugin-update). Claude Code's own marketplaces have a separate auto-update setting. To pull the latest from a marketplace you added, select **Check for updates**. For a marketplace you added yourself from github.com, you can also turn on **Sync automatically**. Marketplaces your organization syncs have their own setting, which [Sync your organization's plugins from a repository](/docs/plugins/org-sync) covers

If a plugin you added doesn't appear where you expect it, [Install plugins in Cowork](/docs/cowork/guide/plugins) covers how the desktop app loads and updates plugins, and [Synced plugins](https://code.claude.com/docs/en/plugins/loading#synced-plugins) covers Claude Code.

## Track plugin usage in your organization

On Team and Enterprise plans, a plugin's page shows how much your organization uses it:

* **Adoption**: the number of people in your organization who used the plugin in the last 30 days. The count updates daily, and usage from older versions of Claude Code and the desktop app may not be counted
* **Activity**: the number of runs in the last 30 days
* **You**: the number of runs by you in the last 90 days. This one appears when you open the plugin from your own list

Where a plugin's page has a **Skills** tab, that tab also shows runs in the last 30 days for each skill.

Plugins you made and plugins shared with you show the organization figures differently:

* **A plugin you made**: its page shows the figures for its published copy when that copy is live in your organization
* **A plugin someone shared with you**: its page doesn't show them

[Publish a plugin to your organization](/docs/plugins/share#publish-a-plugin-to-your-organization) covers publishing.

## Create your own plugin

You can make a plugin of your own from **Add** on [the plugins page](https://claude.ai/customize/plugins).

* **Create with Claude**: start a conversation where Claude builds the plugin with you
* **Create a plugin**: open an editor and write its files directly

[Create a plugin with Claude](/docs/plugins/create-with-claude) covers both, and [Plugin structure and testing](/docs/plugins/build) covers building one as a folder for other people to install. On Team and Enterprise plans, you can then [share the plugin with specific people](/docs/plugins/share#share-a-plugin-with-specific-people) or [publish it to your organization](/docs/plugins/share#publish-a-plugin-to-your-organization).

You can also submit a plugin you build to Anthropic's directory, where, once it's published, people on Free, Pro, Max, Ultra, Team, and Enterprise plans can find and add it. [Build your first plugin](/docs/plugins/quickstart) builds and tests an example plugin, and [Publish to the directory](/docs/directory/publish) covers who can submit and what review involves.

## Next steps

* [Plugin feature support across platforms](/docs/plugins/platform-support): check which of a plugin's components work in chat, Cowork, the desktop app, and Claude Code
* [Manage plugins for your organization](/docs/plugins/admin): make plugins available, installed by default, or required for members
* [Install plugins](https://code.claude.com/docs/en/plugins/install) in the Claude Code docs: install and manage plugins from the command line, including the ones synced from your account
* [Publish to the directory](/docs/directory/publish): submit a plugin to the directory, where Anthropic checks it before it's listed