# Plugin feature support across platforms
Source: https://claude.com/docs/plugins/platform-support

Look up which plugin components and install paths work in claude.ai chat, Cowork, and Claude Code, and why a plugin behaves differently on each.

You can install the same plugin folder everywhere you use Claude, but chat, Cowork, and Claude Code each load a different subset of what the folder can contain. A surface skips a component it doesn't load, so a plugin can look complete in one place and partial in another.

This page is for anyone checking a component or behavior before relying on it, whether you're installing a plugin, building one, or submitting one to the directory.

> [!NOTE]
>
> * If you want to install and manage plugins, see [Plugins](/docs/plugins/overview)
> * If you're building a plugin, see [Plugin structure and testing](/docs/plugins/build)
> * If you run Claude Desktop on your own model provider, see its [Feature matrix](/docs/third-party/claude-desktop/feature-matrix) for feature availability
> * If you want to know where MCP Apps render, see [Add interactive UI with MCP Apps](/docs/connectors/building/mcp-apps/getting-started)

## Compare component support by app

The tables on this page use these column names:

* **Chat**: conversations in claude.ai on the web, in the Claude desktop app, and in the mobile apps
* **Cowork**: Cowork tasks in the desktop app
* **Claude Code**: the terminal, the IDE extensions, and the desktop app's Code tab

A component marked "Ignored" is skipped on that surface, and a component marked "Can't be installed" makes that surface refuse the whole plugin.

| Component | Chat | Cowork | Claude Code | Notes |
| :- | :- | :- | :- | :- |
| Skills (`skills/<name>/SKILL.md`) | Loads | Loads | Loads | [Create custom skills](/docs/skills/how-to) |
| Commands (`commands/*.md`) | Loads as a skill; Claude applies it when it fits | Loads; you run it by typing `/plugin-name:command` | Loads | |
| Agents (`agents/*.md`) | Ignored, except in a conversation with the [unified Claude experience](https://support.claude.com/en/articles/16761823-claude-cowork-and-chat-are-one-claude) | Loads | Loads | |
| Hooks (`hooks/hooks.json`) | Ignored, except in a conversation with the [unified Claude experience](https://support.claude.com/en/articles/16761823-claude-cowork-and-chat-are-one-claude) | Loads | Loads | [Hooks](https://code.claude.com/docs/en/plugins/components#hooks) in the Claude Code docs |
| Remote MCP server, `http` or `sse` with a fixed URL | Listed under **Connectors** on the plugin's page; works once you add or connect it there | Loads; connect it under **Connectors** on the plugin's page | Loads | [Bundle a connector with its skill](/docs/plugins/build#bundle-an-mcp-connector-with-its-skill) |
| Local MCP server, a command the app starts, including `.mcpb` bundles | Ignored | Loads when the Cowork session runs on your computer | Loads | On the web, the plugin's page marks it **Runs in each session** or lists it apart from the plugin's other connectors |
| MCP server that references `${user_config.*}` values | Ignored when the URL contains the reference | Ignored when a referenced option has no default; Cowork doesn't prompt for values | Loads; prompts you for the values | [User configuration](https://code.claude.com/docs/en/plugins/components#user-configuration) |
| Executables in a top-level `bin/` directory | Can't be installed | Can't be installed | Loads | |
| LSP servers, output styles, themes, `settings` | Ignored | Ignored | Loads | [Plugin components](https://code.claude.com/docs/en/plugins/components) |

When you submit a plugin to the directory, the portal shows you the surfaces it supports before you submit. The directory lists a [mod](https://code.claude.com/docs/en/plugins/mods/overview), which is code a plugin names under `modules` in `hooks/hooks.json`, for Claude Code.

## Compare installation, sync, and admin controls

Chat and Cowork read plugins from your claude.ai account, and Claude Code reads them from the machine it runs on.

| | Chat and Cowork | Claude Code | Notes |
| :- | :- | :- | :- |
| Where you add plugins | [The plugins page](https://claude.ai/customize/plugins) in claude.ai or the desktop app | `/plugin` in a session, or `claude plugin install` | [Plugins](/docs/plugins/overview), [Install plugins](https://code.claude.com/docs/en/plugins/install) |
| What an install is attached to | Your account, for the organization you're in | The machine, at user, project, or local scope | |
| Which way installs travel | A plugin you install on your account also appears in Claude Code as a synced plugin at the next session start | A plugin you install from the command line isn't added to your account | [Synced plugins](https://code.claude.com/docs/en/plugins/loading#synced-plugins) |
| Hosts for a marketplace you add yourself | GitHub and GitHub Enterprise repositories, and public GitLab and Bitbucket repositories | Any Git repository, GitHub shorthand, URL, or local path | Repositories your organization syncs to distribute plugins follow [different rules](/docs/plugins/org-sync#plugin-sources-that-organization-sync-accepts) |
| Marketplace and plugin limits | Up to 25 marketplaces that you add yourself, counted for your account in each organization. Each plugin can contain up to 5,000 files and 200 MB, and 200 MB is also the largest file that **Upload plugin** accepts. | No account limits apply; installs are per machine | |
| Install from a file | **Add > Upload plugin** with a zip of the folder | `claude --plugin-dir <path>` for one session | [Plugin structure and testing](/docs/plugins/build#test-the-plugin-on-each-surface) |
| Browse the directory | [The plugins page](https://claude.ai/customize/plugins): in chat on Free, Pro, Max, Ultra, Team, and Enterprise plans, and in Cowork on paid plans. On Team and Enterprise plans, an Owner can [remove the directory as a source](/docs/plugins/admin#manage-synced-marketplaces) for the organization. | `/plugin directory`, in Claude Code v2.1.287 and later. A plugin added from the directory on claude.ai also reaches Claude Code as a synced plugin. | [Publish to the directory](/docs/directory/publish) |
| Organization controls | An Owner sets each plugin to **Not available**, **Available to install**, **Installed by default**, or **Required** | In managed settings, an admin allowlists or blocks marketplaces and force-installs plugins | [Manage plugins for your organization](/docs/plugins/admin), and the [Claude Code equivalent](https://code.claude.com/docs/en/plugins/org) |

## Related resources

* [Plugin structure and testing](/docs/plugins/build): lay out the plugin folder and write the manifest that all three surfaces load
* [Plugin components](https://code.claude.com/docs/en/plugins/components) in the Claude Code docs: look up every component type, including the Claude Code-only ones
* [Manage plugins for your organization](/docs/plugins/admin): as an Owner, set each plugin's availability for members