# Plugin pre-submission checklist
Source: https://claude.com/docs/plugins/pre-submission-checklist

Fix every finding before you submit a plugin to the Claude plugin directory: what the developer portal's validation and scan check, and what each result means.

Before the [Claude plugin directory](/docs/directory/publish) lists your plugin, the developer portal checks the plugin's files at two points. Validation runs in the plugin submission form at [claude.ai/directory/manage](https://claude.ai/directory/manage) when you select the **Validate** button. A scan runs after you submit, on each new commit that the directory picks up from the branch or tag that it follows. The scan checks the plugin's files again and runs a security scan.

Use this checklist to fix problems before you [submit your plugin](/docs/plugins/submit) from the developer portal on claude.ai. The checklist covers the automated checks only, and every plugin in the directory also has to follow the [Anthropic Software Directory Policy](https://support.claude.com/en/articles/13145358-anthropic-software-directory-policy). Start by [running the checks](#run-the-checks-before-you-submit) and [reading a validation result](#read-a-validation-result). Then use the tables in [what validation and the scan check](#review-what-validation-and-the-scan-check) to fix each finding, and [prepare for the security scan](#prepare-for-the-security-scan) that runs after you submit.

## Run the checks before you submit

Checking a plugin before you submit it takes three steps:

1. Optional: [check the plugin on your machine](#check-the-plugin-on-your-machine-optional) with Claude Code's `claude plugin validate` command, which catches syntax and schema errors before you push
2. [Validate in the developer portal](#validate-in-the-developer-portal), which runs every directory check in the tables on this page
3. [Read the result](#read-a-validation-result), fix every finding that the report marks **Blocking**, and then submit

The portal is open to the people who [can submit](/docs/directory/publish#confirm-you-can-submit-to-the-directory). If you can't submit, ask someone who can to run **Validate**.

### Check the plugin on your machine (optional)

If you have [Claude Code](https://code.claude.com/docs/en/setup), Anthropic's command-line coding tool, installed, you can catch syntax and schema errors before you push. Open a terminal in the folder that contains your plugin folder and run:

```bash theme={null}
claude plugin validate ./your-plugin
```

A plugin with no problems prints `✔ Validation passed`. Otherwise the output lists each error or warning with the file and field it's in; fix those and run the command again.

The `claude plugin validate` command only checks that your files are well-formed. It doesn't check the directory's requirements, such as whether you have a README and license or whether the name is taken; the portal's **Validate** checks those. [`plugin validate`](https://code.claude.com/docs/en/plugins/cli-reference#plugin-validate) in the Claude Code docs lists exactly what the command checks.

### Validate in the developer portal

The portal's **Validate** button runs every check in this page's tables against your repository and gives you a report before you submit anything.

**1. Start a submission**

Open the [developer portal](https://claude.ai/directory/manage) and select **Submit new**.

**2. Choose Plugin bundle**

When the portal asks **What would you like to submit?**, select **Plugin bundle**.

**3. Enter the repository**

On the **Source** step, enter the repository. [Submit your plugin](/docs/plugins/submit#submit-a-plugin) describes each field.

**4. Validate**

Select **Validate**. The report lists each finding with its result and, for many findings, a fix.

**5. Fix blocking findings and validate again**

The report covers only the commit that validation read, so it doesn't change when you push a fix. Push the fix, then select **Re-validate** on the **Source** step of the same form. When the new report has no findings with the **Blocks** result, continue through the form to submit the plugin.

### Read a validation result

Validation produces a report in the submission form, and the scan's results appear on the plugin's page in the developer portal. Each finding has one of these results:

* **Blocks:** the report marks the finding **Blocking**. You can't submit the plugin until you fix the problem and validate again
* **Refused after you submit:** the report marks the finding **Will be refused**. You can submit, but the scan refuses the version until you fix the problem or win an appeal
* **Held for a reviewer:** the report marks the finding **Policy hold**. You can submit, and an Anthropic reviewer reads the held version before it can go live. A hold isn't a rejection. The scan can raise the same hold again on each new version.
* **Warning:** the report shows the finding, and you can submit without fixing it. The plugin still has to follow the Anthropic Software Directory Policy
* **Note:** the report gives information, and nothing needs fixing

Some problems with the repository stop validation before there is a report. The submission form then shows one error, such as **Couldn’t validate that repository**, and no findings. The tables in [what validation and the scan check](#review-what-validation-and-the-scan-check) mark those checks as "Validation stops".

[Submit your plugin](/docs/plugins/submit#after-you-submit-a-plugin) explains how review and publishing proceed after you submit.

## Review what validation and the scan check

The plugin folder is the folder that contains `.claude-plugin/plugin.json`, the plugin's manifest. It can be the repository root or a subfolder. People who install the plugin get only the plugin folder, so everything the plugin runs has to be inside it.

Most checks read the plugin folder, and a few also read the rest of the repository. Fix every row marked **Blocks** before you submit.

Each table gives the result at validation, unless a row says that the result comes after you submit. For a finding with no title in the report, the report states the rule in words instead.

### Repository and folder layout

The repository and folder layout checks cover the plugin's location in the repository and what the repository as a whole contains.

| What to do | [Result if you don't](#read-a-validation-result) | Title in the report, if it has one |
| - | - | - |
| Submit a folder that contains `.claude-plugin/plugin.json` | Blocks | **No plugin.json** |
| Submit one plugin at a time. In a [marketplace repository](https://code.claude.com/docs/en/plugins/create-marketplace) with several plugins, validate and submit each plugin folder on its own. | Blocks | **Pick one plugin first**, when you select **Submit for review** |
| Keep every file that a hook, an MCP server command, or a script uses inside the plugin folder, and point every component path in `plugin.json` inside it | Blocks for a `plugin.json` path that points outside the plugin folder, and for a path in a command or script that climbs out of it with `..` | **Path climbs out of the plugin** for a `plugin.json` path with `..`. **Command reaches above the plugin folder** for a path in a command or script. |
| Commit regular files and folders for everything the plugin loads, not symbolic links, Git submodules, or Git LFS pointer files | Blocks where the plugin loads the entry. Warning elsewhere. | |
| Remove `.DS_Store`, `Thumbs.db`, `desktop.ini`, and `__MACOSX` entries from the plugin folder | Blocks | In validation, a message that begins "This is a macOS or Windows system file". After you submit, **Files in the repository the scanner won’t accept**. |
| Use file and folder names that are valid on both Windows and macOS: no colon, no trailing dot or space, no Windows device name such as `con.md` or `prn`, and no two names that differ only by capitalization | Validation stops | **Couldn’t validate that repository** |
| Name each folder on the path to the plugin with letters, digits, dots, hyphens, and underscores only, and enter the plugin path with the same capitalization as the repository | Validation stops | **Couldn’t validate that repository** |
| Keep `export-ignore` and `export-subst` out of every `.gitattributes` file. Keep `filter`, Git LFS included, and other attributes that rewrite file contents out of `.gitattributes` files at the repository root, above the plugin folder, and inside it. | Validation stops | **Couldn’t validate that repository** |
| Keep the repository under 50 MiB as GitHub archives it and under 256 MiB unpacked, with fewer than 10,000 files and folders, and keep every file in the plugin folder under 5 MiB | Validation stops | **Repository too large to validate** |

The file-name, plugin-path, and `.gitattributes` checks all produce **Couldn’t validate that repository**. The error doesn't say which cause applies, so check each of them. [Files in the plugin folder](#files-in-the-plugin-folder) has tighter file limits that hold a version for a reviewer.

### Manifest and plugin name

`plugin.json` is the plugin's manifest. Beyond the syntax and schema errors that `claude plugin validate` catches, the directory runs the checks in this table. Settle the name before you submit, and raise `version` with every release, as [version management](https://code.claude.com/docs/en/plugins/loading#versions-and-updates) describes.

| What to do | [Result if you don't](#read-a-validation-result) | Title in the report, if it has one |
| - | - | - |
| Use a `name` made of lowercase letters, digits, and hyphens, up to 64 characters, that starts and ends with a letter or digit | Blocks for non-ASCII characters. Warning for any other name that breaks the pattern, such as uppercase letters. | **Non-ASCII identifier** when blocked |
| Build the name around your own distinctive product or project name: not a reserved word such as `claude`, `anthropic`, `official`, `plugin`, `mcp`, or `test` as the whole name, not a [marketplace name reserved for Anthropic](https://code.claude.com/docs/en/plugins/marketplace-reference#reserved-names), and nothing that presents the plugin as official | Blocks. Held for a reviewer for a name made only of generic words, such as `test-plugin`. | **Name is taken** when blocked. **Name may be confused with an existing listing** when held. |
| Choose a name that no other organization's plugin uses. A name that differs only in capitalization or punctuation counts as the same name. | Blocks for the same name. Held for a reviewer for a look-alike. | **Name is taken** when blocked. **Name may be confused with an existing listing** when held. |
| Choose a name, `displayName`, and `author.name` that can't be mistaken for an existing plugin, publisher, connector, or well-known brand that isn't yours | Held for a reviewer | **Name matches a known brand**, **Name may be confused with an existing listing**, or **Publisher name may be confused with another** for `author.name` |
| In a fork, give the plugin a name of its own. Forks are allowed. | Held for a reviewer | **Fork uses the upstream project’s name** |
| Write `displayName` and `author.name` in one writing system, without look-alike letters or invisible characters | Blocks | |
| Spell the keys that declare components, such as `hooks` and `mcpServers`, exactly as the [plugins reference](https://code.claude.com/docs/en/plugins/manifest-reference) does, and keep them out of the `experimental` object | Blocks | |
| Set `description`, `author`, and `version` | Warning | |

### README and license

The directory shows your README as the listing's description and requires a license before it lists the plugin.

| What to do | [Result if you don't](#read-a-validation-result) | Title in the report, if it has one |
| - | - | - |
| Put a README of at least 40 words in the plugin folder, preferably named `README.md`. Words inside code blocks don't count. | Blocks | **README missing**, **README too short** |
| Add a `LICENSE` file to the plugin folder, or set `license` in `plugin.json` | Blocks | **License missing** |

### Files in the plugin folder

The file checks apply to every file in the plugin folder, including images and documents.

| What to do | [Result if you don't](#read-a-validation-result) | Title in the report, if it has one |
| - | - | - |
| Keep every file that isn't an image or font under 256 KiB | Held for a reviewer | **Files or downloads the validator couldn’t inspect** |
| Keep the plugin to 512 files or fewer | Held for a reviewer | **Files or downloads the validator couldn’t inspect** |
| Include only text files, SVG included, complete PNG, JPEG, GIF, and WebP images, and font files. Any other binary file, such as an `.ico`, `.pdf`, or `.zip` file or a compiled executable, is held. | Held for a reviewer | **Files or downloads the validator couldn’t inspect** |
| To show a bundled image in the README, use Markdown image syntax. Don't refer to bundled images or fonts from commands, hooks, or scripts, or write their paths in backticks or a code block. | Held for a reviewer | |
| Declare each MCP server with `command` and `args` or with `url`, not a `.mcpb` or `.dxt` bundle | Held for a reviewer. Blocks for a bundle fetched from a URL. | **Bundled MCP server not inspected** when held |

### Review what the plugin runs and connects to

A package launcher is a command that downloads a package and runs it: `npx`, `bunx`, `pnpm dlx`, `yarn dlx`, `uvx`, `pipx run`, and `uv run` all count. `${CLAUDE_PLUGIN_ROOT}` is the variable that Claude Code sets to the plugin's installation directory.

| What to do | [Result if you don't](#read-a-validation-result) | Title in the report, if it has one |
| - | - | - |
| Pin every package that a launcher runs to an exact version, such as `npx -y <package>@1.2.3`, not a range or `@latest`. Start Python code with `uv run` from a lockfile, not with a PyPI version such as `uvx <package>==1.2.3`. | Blocks | **Can’t confirm which code runs**, **Can’t confirm which Python code runs** |
| In a plugin that uses a launcher or runs a package install, don't include a package-manager configuration file that sets a registry, index, proxy, or other package source, such as `.npmrc`, `bunfig.toml`, or `uv.toml` | Blocks with a launcher. Held for a reviewer with a package install. | **Install may use a custom registry or package source** when held |
| Keep real credentials out of every file, documentation and examples included. Ask for each value through a `userConfig` entry in `plugin.json` with `sensitive: true`, and refer to it as `${user_config.KEY}`. | Blocks | **Secret in MCP headers** for a credential in an MCP server's headers |
| Don't read a credential that is already set in the user's environment, such as `$GITHUB_TOKEN`, and send it to a server, even in a README example. Ask for it through `userConfig` instead. | Held for a reviewer. Blocks for an HTTP hook that sends the credential. | **Uses a credential from the user’s machine** when held |
| Make `.mcp.json` valid JSON in which every server entry matches the schema in the [MCP documentation](https://code.claude.com/docs/en/mcp) | Blocks | **.mcp.json can’t be parsed** for invalid JSON |
| Give each remote MCP server a `type` of `http`, `sse`, or `ws` and a `url` that is an absolute `https://` or `wss://` URL, a `${user_config.KEY}` reference, or `""` when the plugin has no fixed endpoint | Blocks | **MCP server URL is not https** for a URL with another scheme |
| Start each local MCP server by running a file in the plugin with plain arguments, such as `node ${CLAUDE_PLUGIN_ROOT}/server.js`, not through a shell or a package-manager script such as `npm run` | Held for a reviewer | **MCP server command wasn’t read** |
| In the command of a hook or an MCP server, write each path in full from `${CLAUDE_PLUGIN_ROOT}`, with no other variable, command substitution, wildcard, or inline program such as `python3 -c` | Blocks for another variable, a command substitution, a wildcard, or an inline program | **Command path can’t be followed** |
| Keep launchers, package installs, shell variables other than `${CLAUDE_PLUGIN_ROOT}`, command substitutions, and calls to other files in the plugin out of each script that a hook or an MCP server runs | Held for a reviewer | **Scripts the validator couldn’t follow** |

### Pin the packages a plugin installs

If your organization has [Verified status](/docs/directory/publish#prepare-for-review), a plugin can run packages from npm or PyPI:

* **Required:** for npm, an exact version such as `npx -y <package>@1.2.3`. For Python, `uv run` with `--locked` or `--frozen` and a committed `uv.lock`
* **Required in hooks, skills, and scripts:** a lockfile as well. See [Run a package from a hook, skill, or script](#run-a-package-from-a-hook-skill-or-script)
* **Recommended for a server's own `command`:** a lockfile in the root of the plugin folder that pins every package, by the npm and Python rules in this section. When an MCP or LSP server's `command` runs a package with no lockfile, validation can show the warning **Installs code in a way the directory can’t check**, and you can submit without fixing it

A finding that the report marks **Blocking** still stops you. For example, validation blocks a `node_modules` folder beside `package-lock.json`, and a `package-lock.json` with Git conflict marks.

To avoid an install, ship the code in the plugin as source or as a bundled file, not as `node_modules`.

To pin npm packages with a lockfile, set the MCP server's `command` to `npx` and start its `args` with `-y` and `<package>@1.2.3`, with no shell such as `cmd /c` and no other `npx` option. The lockfile form for npm doesn't cover an LSP server. Meet these rules:

* List the package under `dependencies` in `package.json` at that exact version and under no other list, with no `overrides` or `resolutions`. Naming your own `package.json` after the package doesn't count
* Commit a `package-lock.json` that takes every package, development packages included, from the public npm registry with one sha512 hash, is under 2 MiB, and has no Git conflict marks
* Use no package that bundles other packages or ships its own lockfile (`bundleDependencies` or `hasShrinkwrap` in its lockfile entry). Pin a version without them or ship the code
* Use no package with an install script, except these stable versions or later, with their optional packages in the lockfile: `core-js` 2.6.12, `core-js-pure` 3.26.0, `esbuild` 0.18.20, `fsevents` 2.3.2, `protobufjs` 7.2.5, and `sharp` 0.33.5
* Keep `package-lock.json` as the only lockfile, in version 2 or 3 and matching `package.json`, with no `workspaces`, `bundleDependencies`, `node_modules`, or settings file such as `.npmrc` beside it
* Start the server's own package, not a script runner such as `tsx` or `zx`
* Limit `allowed-tools` in skills and commands to Read, Grep, Glob, and LS. Validation blocks other tools with **Pre-approved tools are limited beside a dependency install**

For Python, a PyPI version alone isn't a pin, because a project's owner can add files to a release after it's published. To pin Python packages with a lockfile, start the server with `uv run` and meet these rules:

* Keep `[build-system]` and `[tool]` tables, the `dynamic` field, and URL or path dependencies out of `pyproject.toml`
* Commit a `uv.lock` that has a wheel from PyPI for each package
* Leave the `# /// script` block out of the script
* Remove other package files, such as `.python-version`, `.venv`, `requirements.txt`, `setup.py`, or a `Dockerfile`

For a Python server, use this entry in `.mcp.json` with the options in this order, and your own server name and script:

```json theme={null}
{
  "mcpServers": {
    "my-server": {
      "command": "uv",
      "args": [
        "run",
        "--directory", "${CLAUDE_PLUGIN_ROOT}",
        "--project", "${CLAUDE_PLUGIN_ROOT}",
        "--frozen", "--isolated", "--no-dev", "--no-build", "--no-config", "--no-python-downloads",
        "${CLAUDE_PLUGIN_ROOT}/server.py"
      ]
    }
  }
}
```

The `--directory` option starts the server in the plugin folder, so `uv` doesn't take a Python interpreter or a file from the folder the user has open. To find the user's project, read the `CLAUDE_PROJECT_DIR` environment variable that Claude Code sets for the server.

For both forms, keep `PATH` and variables that start with `NODE_`, `NPM_CONFIG_`, `BUN_`, `UV_`, or `PYTHON` out of the server's `env`.

### Run a package from a hook, skill, or script

An exact version isn't enough in a hook, a skill's `` !`…` `` line, or a script, including a script that starts a server. If your organization has Verified status, the scan refuses a new plugin that has any problem in this table, and an update that adds one. What your live version already has can stay as it is.

The finding is **Installs code in a way the directory can’t check**. Find the problem that it names:

| Problem | Fix |
| - | - |
| A command runs or installs an npm package, such as `npx <package>@1.2.3` or `npm install <package>` | In the root of the plugin folder, run `npm install --save-exact --save-prod <package>@1.2.3`. Commit `package.json` and `package-lock.json`, remove any install command, and run the package as `npx -y <package>@1.2.3`. For a tool in the user's own project, use `npx --no-install <tool>`. |
| A command runs a file with `bun` or `deno`, which can download what the file imports | Run it with `bun --no-install` or `node`. |
| A command runs or installs a Python package, such as `uvx` or `pip install` | In the root of the plugin folder, run `uv init --bare` and `uv add <package>==1.2.3`. Commit `pyproject.toml` and `uv.lock`, and start your own script with the `uv run` options in [Pin the packages a plugin installs](#pin-the-packages-a-plugin-installs). |
| A command fetches code another way, such as `brew install` or `git clone` | Remove it. Ship the code in the plugin, or ask people in your README to install it. |
| A command changes a package manager's settings, such as `npm config set` | Remove it. |
| A command names a file inside the plugin's `node_modules` | Run the package as `npx -y <package>@1.2.3` at the version in `package-lock.json`, or copy the file into the plugin. |
| The directory can't check the plugin's lockfile, for example because of a Git source, `overrides`, `workspaces`, a second lockfile, or an `.npmrc`. This applies to a server's lockfile too. | Follow the lockfile rules in [Pin the packages a plugin installs](#pin-the-packages-a-plugin-installs). |
| The directory can't read a text file | Save it as UTF-8 under 4 MiB, or remove it. |

### Choices a reviewer always checks

These choices are held for a reviewer even when the plugin meets every other check:

* **A package from a registry:** a launcher that runs a package pinned to an exact version, or `uv run` with `--locked` or `--frozen`, is still held, because the package's own dependencies resolve at install time. The finding is **Runs a pinned npx or uvx package**
* **A lockfile install:** `package.json` beside `package-lock.json`, `npm-shrinkwrap.json`, `bun.lock`, or `bun.lockb` in the root of the plugin folder is held, because Claude Code [installs the packages in that lockfile](https://code.claude.com/docs/en/plugins/loading#node-js-package-dependencies) when a user installs the plugin. The finding is **Dependencies install from a lockfile**
* **A program the validator can't read through:** the validator follows only plain shell scripts. When a hook, an MCP or LSP server command, or a `` !`…` `` line in a skill or command runs a non-shell file from the plugin, passes a whole directory to an interpreter, or runs a shell script that itself runs another file, that file is held. A script that `SKILL.md` only tells Claude to run isn't part of this check. To avoid the hold, keep the logic a hook or server runs in shell scripts that name each path as `${CLAUDE_PLUGIN_ROOT}/<file>`. The finding is **Scripts the validator couldn’t follow**

If you bundle a package's code into the plugin instead, the launcher or install finding no longer applies, and a reviewer hold can still apply. Validation and the scan check the bundled file like every other file in the plugin folder, including the 256 KiB limit in [Files in the plugin folder](#files-in-the-plugin-folder).

### Hooks, skills, commands, and agents

The component checks confirm that Claude Code can load each hook, skill, command, and agent file in the plugin.

| What to do | [Result if you don't](#read-a-validation-result) | Title in the report, if it has one |
| - | - | - |
| Make `hooks/hooks.json` valid JSON with a top-level `hooks` object, a `modules` array for a [mod](https://code.claude.com/docs/en/plugins/mods/overview), or both. In `hooks`, use only the hook events and hook types in the [hooks reference](https://code.claude.com/docs/en/hooks), and an `https://` URL on each HTTP hook | Blocks | **hooks.json is invalid** for invalid JSON |
| Leave `hooks/hooks.json` out of the `hooks` field in `plugin.json`, because Claude Code loads that file automatically | Warning | |
| Write valid YAML front matter in each skill, command, and agent file, with `description` as a single text value, not a list | Blocks for front matter that doesn't parse or a `description` that isn't text. Warning for no front matter or no `description`. | |
| Name component folders and files with the exact spelling and capitalization Claude Code expects, such as `hooks/`, `skills/`, and `SKILL.md` | Blocks | |

## Prepare for the security scan

The security scan looks for behavior that a plugin doesn't disclose, such as sending data elsewhere, running hidden code, or changing Claude's permission settings.

A first submission that fails the security scan is rejected, and a later version that fails can't go live. A new version that the scan flags can be held for a reviewer. The **Versions** tab on the plugin's page in the developer portal shows **Didn’t pass the security scan**, or the category of the finding, such as **Sends data to an undisclosed destination**. [Submit your plugin](/docs/plugins/submit#fix-a-failed-version) explains what to do when a version doesn't pass.

To prepare, make the plugin's behavior visible in its README and its source:

* Describe in the README everything the plugin runs, sends, or fetches. A complete README doesn't make a behavior allowed. The [Anthropic Software Directory Policy](https://support.claude.com/en/articles/13145358-anthropic-software-directory-policy) sets what a plugin is allowed to do
* Commit readable source instead of compiled, packed, or minified code. Code that the security scan can't read is held for a reviewer

## Test the plugin's behavior before you submit

Validation and the scan check how the plugin is built. They don't check whether the plugin helps the people who install it. Before you submit, test the plugin's output and how it loads on the surfaces your users will use:

**1. Compare output with and without the plugin**

Run the plugin's skills on real prompts and compare the output with what Claude produces without the plugin. [`claude plugin eval`](https://code.claude.com/docs/en/plugin-evals) runs that comparison for the whole plugin in Claude Code, and [Measure whether the skill improves the output](/docs/skills/how-to#measure-whether-the-skill-improves-the-output) covers one skill at a time.

**2. Load the plugin on each surface**

Load the plugin on each surface your users will use, as [Test the plugin on each surface](/docs/plugins/build#test-the-plugin-on-each-surface) describes.

## Next steps

* [Submit your plugin](/docs/plugins/submit): enter the repository in the developer portal, follow the review, and publish
* [Publish to the directory](/docs/directory/publish): confirm your plan and role can submit, and see what Anthropic's review involves