# Build your first plugin
Source: https://claude.com/docs/plugins/quickstart

Build a plugin with one skill and an optional MCP connector, test it in Claude Code, validate it, and push it to GitHub, ready to submit your own.

By the end of this quickstart, you have a working example plugin with one skill and, optionally, one remote MCP connector, tested in Claude Code, validated, and pushed to GitHub, which is everything a plugin needs before you submit it to [Anthropic's directory](/docs/directory/publish). A plugin is a folder that packages skills, MCP connectors, commands, and agents, in any combination, so that people add them together.

This quickstart is for developers who have Claude Code installed and want to learn the plugin format by building one. You can follow it with a product that has a remote MCP server, or with only a skill.

> [!NOTE]
>
> * If you want to make a plugin from a conversation without writing files, see [Create a plugin with Claude](/docs/plugins/create-with-claude)
> * If you want to distribute a plugin only inside your own organization, see [Roll out a plugin to your whole organization](/docs/plugins/org-rollout)
> * If you want to look up the folder layout, the manifest fields, or what each surface loads, see [Plugin structure and testing](/docs/plugins/build)

## Before you create the plugin

Check that you have each of these before you create the plugin:

* **Claude Code**: [install Claude Code](https://code.claude.com/docs/en/setup). You use it to test and validate the plugin
* **A GitHub repository**: the directory reads plugins from repositories on github.com, and the repository must be public before the listing goes live

## Create the plugin

The steps in this section build a plugin named `expense-reports` for a fictional finance product whose MCP server is at `mcp.example.com`. Replace the names and values with your own.

**1. Write the manifest**

Create a folder named `expense-reports`, and create `.claude-plugin/plugin.json` inside it. Put only the manifest inside `.claude-plugin/`. Everything else goes at the plugin's top level.

The example has the fields that every surface and the directory read:

```json theme={null}
{
  "name": "expense-reports",
  "displayName": "Expense Reports",
  "version": "1.0.0",
  "description": "File, track, and approve expense reports from a conversation, using your finance system's connector and your company's approval rules.",
  "author": { "name": "Example Corp", "url": "https://example.com" },
  "license": "MIT"
}
```

People install and refer to the plugin by its `name`. Use lowercase words joined by hyphens, make the name specific to your product, and never change it after release. [Manifest and plugin name](/docs/plugins/pre-submission-checklist#manifest-and-plugin-name) lists the directory's checks on the name.

**2. Add a skill**

Create `skills/file-expense/SKILL.md`. A skill tells Claude when and how to do a task. The example calls tools from the MCP connector that you add in the next step, so leave the tool calls out of your own skill if your plugin has no connector:

```markdown theme={null}
---
name: file-expense
description: File an expense report. Use when the user mentions a receipt, reimbursement, or expense, or asks to submit spending for approval.
---

To file an expense:

1. Ask for the receipt if the user hasn't attached one, and read the amount, date, merchant, and currency from it.
2. Call the expenses connector's `create_report` tool with those fields. Default the category from the merchant type; ask only if it's ambiguous.
3. If the amount is over the user's approval limit (check with `get_policy`), add their manager as approver before submitting.
4. Reply with the report number and its approval status. Don't paste the full API response.
```

Claude decides when to load the skill from the `description` line, so write it as the situations a user would be in. [Create custom skills](/docs/skills/how-to) covers the frontmatter fields, resource files, scripts, and testing.

**3. Add an MCP connector**

Skip this step if your plugin has only a skill. If your product has a remote MCP server, create `.mcp.json` at the plugin root and reference the server by URL:

```json theme={null}
{
  "mcpServers": {
    "expenses": {
      "type": "http",
      "url": "https://mcp.example.com/mcp"
    }
  }
}
```

There is no server at `mcp.example.com`, so this example connector fails to connect when you test the plugin. Replace the URL with your own server's, or leave `.mcp.json` out.

Don't put API keys or other secrets in this file, because every person who installs the plugin receives its files. On claude.ai and in Cowork, the entry is listed on the plugin's **Connectors** tab, where the user [adds or connects it](/docs/plugins/overview#bundled-connectors) and signs in through your server's OAuth flow. On Team and Enterprise plans, an Owner adds the connector for the organization, and members then connect with their own account.

**4. Write the README**

Create `README.md` in the plugin folder with at least 40 words. Words inside code blocks don't count. Say what the plugin does, how to use it, and what data it sends. The directory shows your README as the listing's description, and [README and license](/docs/plugins/pre-submission-checklist#readme-and-license) lists what validation checks.

This README covers those three points for the example plugin:

```markdown theme={null}
# Expense Reports

File, track, and approve expense reports from a conversation with Claude.

## Use it

Attach a receipt and ask Claude to file it. Claude reads the amount, date,
and merchant, files the report through the Expense Reports connector, and
replies with the report number. Ask what's waiting on you to list the
reports that need your approval.

## Data

The plugin sends receipt details and report fields to your Example Corp
account through mcp.example.com. It stores nothing itself.
```

**5. Check the license**

The directory requires a `LICENSE` file in the plugin folder or `license` in `plugin.json`, and validation blocks a plugin that has neither. The example manifest sets `license`, which meets the requirement. If you remove that field, add a `LICENSE` file to the plugin folder instead.

## Test the plugin in Claude Code

Load the plugin from your working copy before you push it. From the folder that contains `expense-reports`, start a Claude Code session with the plugin loaded:

```bash theme={null}
claude --plugin-dir ./expense-reports
```

In that session, your skill appears as `/expense-reports:file-expense`. If you added the connector, `/mcp` shows the server's connection state. With the example's `mcp.example.com` URL, the `expenses` server shows as failed because no server exists at that address, and Claude reports that it can't reach the server when the skill calls its tools.

To try the skill, describe one of the situations that its `description` line names, such as a receipt you want reimbursed. Claude decides when to load the skill from that line.

To test the plugin on claude.ai and in Cowork as well, see [Test the plugin on each surface](/docs/plugins/build#test-the-plugin-on-each-surface).

## Validate the plugin

Run `claude plugin validate` on the folder to catch syntax and schema errors on your machine before you push:

```bash theme={null}
claude plugin validate ./expense-reports
```

The command prints `✔ Validation passed` when the manifest and the component files parse, and names the field to fix when they don't.

The plugin is checked at these points before it's listed, and the portal checks more than the command does:

* **The command**: checks the plugin for syntax and schema errors
* **Validate in the developer portal**: the **Validate** button in the [developer portal](https://claude.ai/directory/manage) runs every validation check. The directory's own checks, such as the README, license, and name checks, run there and not in the command
* **The scan after you submit**: checks the plugin's files again and runs a security scan

The [Plugin pre-submission checklist](/docs/plugins/pre-submission-checklist) lists every check and what each result means.

## Push the plugin to GitHub

The directory reads plugins from repositories on github.com, so the plugin folder goes in a GitHub repository.

**1. Create the repository**

Create an empty repository on github.com for the plugin. The repository must be public before the listing goes live.

**2. Remove system files**

Remove `.DS_Store`, `Thumbs.db`, `desktop.ini`, and `__MACOSX` entries from the plugin folder, and add them to `.gitignore`. Validation blocks a plugin that contains them.

**3. Commit and push**

From inside the `expense-reports` folder, commit the files and push them. The example pushes to a repository named `example-corp/expense-reports`, so replace that name with your own:

```bash theme={null}
git init -b main
git add .
git commit -m "Add the expense-reports plugin"
git remote add origin https://github.com/example-corp/expense-reports.git
git push -u origin main
```

The repository's page on github.com now shows `.claude-plugin/`, `skills/`, and the other plugin files at the repository root.

## Submit your own plugin

The `expense-reports` plugin you built on this page is a small demonstration of the format, so there's no reason to submit it: the directory is for plugins other people will use, and it refuses a name another organization has already listed. Use the same steps to build your own plugin, with its own name, skills, and connector.

When your plugin validates and is pushed to a public GitHub repository, submit it from the developer portal at [claude.ai/directory/manage](https://claude.ai/directory/manage): select **Submit new**, choose **Plugin bundle**, and follow [Submit a plugin](/docs/plugins/submit#submit-a-plugin) for each field and for what happens after you submit. If your plugin points at a remote MCP server you run, [submit that server as a connector too](/docs/directory/publish#submit-your-plugin-and-your-mcp-server-as-a-connector). [Who can submit to the directory](/docs/directory/publish#confirm-you-can-submit-to-the-directory) has the plan and role requirements.

## Next steps

* [Plugin structure and testing](/docs/plugins/build): look up the folder layout and manifest fields, and test on claude.ai and in Cowork
* [Plugin pre-submission checklist](/docs/plugins/pre-submission-checklist): fix each validation and scan finding before you submit
* [Submit a plugin](/docs/plugins/submit): fill in each portal field, then publish and update the listed plugin
* [Track your submission](/docs/directory/submission-status): check what your submission's status means and who acts next
* [Plugin feature support across platforms](/docs/plugins/platform-support): check which of the plugin's components load in chat, Cowork, and Claude Code
* [`claude plugin eval`](https://code.claude.com/docs/en/plugin-evals): write eval cases and compare the plugin's results against a run without the plugin