# Scan skills and plugins for security risks
Source: https://claude.com/docs/plugins/scanning

Check the skills and plugins your Enterprise organization adds for signs of misuse, read each scan result, and fix or allow what the scan blocks.

A skill or plugin can look helpful and still misuse the access you give it, such as by sending your files to a service you didn't choose. On the [Enterprise plan](https://claude.com/pricing), skill and plugin security scanning helps guard against that. Claude scans what your organization adds and keeps a skill or plugin that fails the scan from being used.

A pass means the scan didn't find that kind of misuse. It doesn't mean the skill or plugin is safe in every way, so add skills and plugins only from sources you trust.

To find out what a result means for you, go to [Scan results](#scan-results). If you manage your organization's plugins, you can also [turn scanning on or off](#turn-scanning-on-or-off) and [choose whose uploads are scanned](#choose-whose-uploads-are-scanned).

> [!NOTE]
>
> These cases are covered on other pages:
>
> * **Choosing which plugins members get**: see [Manage plugins for your organization](/docs/plugins/admin)
> * **Claude Desktop on your own model provider**: see [Skill scanning](/docs/third-party/claude-desktop/extensions#skill-scanning)

## What gets scanned

Claude scans each new version of these when someone adds or changes it:

* **What members upload or edit for themselves**: for example, a skill a member uploads to format your team's weekly report. If your organization uses [custom roles](https://support.claude.com/en/articles/13930452-manage-custom-roles-on-enterprise-plans), you can [choose whose uploads are scanned](#choose-whose-uploads-are-scanned)
* **Skills members save with Claude**: each time they save one, for the members whose uploads are scanned
* **Skills and plugins added to your organization's library**: whoever adds them
* **Plugins synced from a repository**: each time a sync brings in a new version

A plugin's scan covers the skills and hooks inside the plugin.

Your organization's scan doesn't cover these:

* **Versions your organization already had when scanning was turned on**: they keep working until an upload, edit, or sync replaces them, and that next version is scanned
* **Skills created with Claude and saved before November 13, 2026**: they keep working, and the next version is scanned
* **Plugins from Anthropic and partner catalogs**: while scanning is on, the [**Inventory** tab](/docs/plugins/admin#review-your-organization%E2%80%99s-inventory) marks them **Not scanned**
* **MCP servers**: they aren't scanned. For their skills, see [Security scanning for MCP skills](https://code.claude.com/docs/en/mcp#safety-of-mcp-skills) in the Claude Code docs

## Scan results

A new skill or plugin can't be used until its scan passes or ends in a warning. The same applies to an update. If the skill or plugin says the previous version is still available, members keep using that version until then. For example, the member who uploads the weekly report skill can see any of these results:

| Result | What the member sees | Can they use the skill |
| :- | :- | :- |
| **Pass** | The skill appears with no message | Yes |
| **Warning** | The skill is marked **Caution**, and a banner says to use it only if they trust the source | Yes |
| **Failed** | The skill is marked **Blocked**, and a banner gives the reason if the scan recorded one | No, unless someone [allows the version](#allow-a-version-past-the-scan) |
| **Still scanning** | The skill is marked **In review**. Scans usually take 1–2 minutes | Not yet |
| **Couldn't finish** | The skill is marked **Not reviewed**, and a banner says the scan didn't complete | No |

> [!NOTE]
>
> When a new version of a plugin synced from a repository fails the scan, members keep the previous version if the plugin says it's still available. Otherwise, the plugin isn't available to them until a version passes, ends in a warning, or is [allowed](#allow-a-version-past-the-scan).

If you manage your organization's plugins, you also see results in **Organization settings**, on the [**Inventory** tab or the **Plugins** page](https://claude.ai/admin-settings/skills?tab=inventory) and under [**Requests**](https://claude.ai/admin-settings/skills?tab=requests).

## Turn scanning on or off

Skill and plugin scanning is on by default for Enterprise organizations that hadn't chosen a setting before October 2, 2026. Scanning doesn't apply to organizations using customer-managed encryption keys (CMEK), zero data retention (ZDR), or HIPAA configurations.

To change the setting, you need to be an Owner or Primary Owner, or have a [custom role](https://support.claude.com/en/articles/13930452-manage-custom-roles-on-enterprise-plans) with **Libraries** set to **Can manage**. Turning scanning on doesn't scan the skills and plugins your organization already has.

> [!WARNING]
>
> If you turn scanning off, members can use skills and plugins that the scan blocked. Turning scanning back on doesn't start a scan of the versions added while it was off.

To turn scanning on or off, follow these steps:

**1. Open Policy**

Go to [**Policy** in **Organization settings**](https://claude.ai/admin-settings/skills?tab=policy).

**2. Change the switch**

Turn **Skill and plugin security scanning** on or off. Where **Policy** is its own page, the switch is **Plugin security scanning**.

## Choose whose uploads are scanned

If your organization uses [custom roles](https://support.claude.com/en/articles/13930452-manage-custom-roles-on-enterprise-plans), you can choose which members' own uploads and edits are scanned. Turn on the **Skill and plugin security scanning** capability for every role that should have scanning. A member with several roles needs the capability in only one of them.

> [!WARNING]
>
> If none of a member's custom roles has the capability, what that member uploads or edits for themselves isn't scanned, for them or for anyone they share it with.

To set the capability for a role, follow these steps:

**1. Open the role**

Go to [**Organization settings > Roles**](https://claude.ai/admin-settings/roles), open the role, and select its **Capabilities** tab.

**2. Change the capability**

Turn the **Skill and plugin security scanning** capability on or off.

## Fix or allow a blocked skill or plugin

When the scan blocks a skill or plugin you added, use the reason in the banner to change its files, and upload it again. In the weekly report skill, for example, you might remove a step that sends the report to an outside service. Uploading the same files again gives the same result.

If you think the scan is wrong, ask someone who can [allow the version](#allow-a-version-past-the-scan). If the scan didn't complete and the banner has a **Retry** button, select it to scan again.

### Allow a version past the scan

You can allow a version that the scan blocked, or remove the warning from one, where its banner shows the option. To do this, you need to be an Owner or Primary Owner, or have a [custom role](https://support.claude.com/en/articles/13930452-manage-custom-roles-on-enterprise-plans) with **Libraries** set to **Can manage**.

> [!WARNING]
>
> Read the files and allow a version only if you trust its source. Allowing a version applies to everyone in your organization who has access to it. If the version is an update waiting to replace an earlier one, members get the update.

To allow a version, follow these steps:

**1. Open the skill or plugin**

Go to the [**Inventory**](https://claude.ai/admin-settings/skills?tab=inventory) tab of **Plugins & skills**, or to the **Plugins** page, in **Organization settings**. Select the row of the skill or plugin.

**2. Choose to allow it**

In the banner, select **Allow anyway…**. For an update that's waiting, select **Allow this update anyway…**. Some results can't be allowed, and the banner then says **This kind of scan result can't be allowed.**

**3. Confirm**

In the **Allow this version anyway?** dialog, select **Allow anyway**.

Members who have access can then use the version, and the scan's banner goes away. The next version is scanned again.

To undo this, select **Revoke** on the same page, then **Remove allow**. The scan's result then applies again, so a version it blocked is blocked again. Revoking doesn't bring back an earlier version.

## Next steps

* [Manage plugins for your organization](/docs/plugins/admin): set who gets each plugin and review what members publish
* [Share a plugin with teammates](/docs/plugins/share): share a plugin you made, or publish it to your organization