# Share a plugin with teammates
Source: https://claude.com/docs/plugins/share

Share a plugin you made with specific people in your Team or Enterprise organization, or publish it to your organization's library.

On a Team or Enterprise plan, you can get a [plugin](/docs/plugins/overview) you made to other people in your organization. You share it with specific people yourself, or you publish it to your organization's library, where an Owner decides who can find and install it.

This page is for someone on a Team or Enterprise plan who created or uploaded a plugin, for example with [Create a plugin with Claude](/docs/plugins/create-with-claude).

> [!NOTE]
>
> * If you're an Owner reviewing what members publish, see [Manage plugins for your organization](/docs/plugins/admin)
> * If you want a wider audience than your organization, see [Plugin structure and testing](/docs/plugins/build) and [Publish to the directory](/docs/directory/publish)

To give the plugin to people you name, go to [Share a plugin with specific people](#share-a-plugin-with-specific-people). To reach the whole organization, go to [Publish a plugin to your organization](#publish-a-plugin-to-your-organization).

## Share a plugin with specific people

On a Team or Enterprise plan, you can give a plugin you created or uploaded to specific people in your organization yourself. You don't need an Owner, and nothing is published or reviewed.

### Choose how to distribute a plugin

You can get the plugin to specific people, to your organization's library, to someone outside your organization, or to a wider audience:

* **Share**: specific people in your organization get the plugin from you directly
* **Publish to org**: the plugin goes to your organization's library, where an Owner decides who can find and install it. See [Publish a plugin to your organization](#publish-a-plugin-to-your-organization)
* **The plugin file**: someone in another organization or on a personal plan adds the `.plugin` file or a zip of the plugin with [**Add > Upload plugin**](/docs/plugins/overview#upload-a-plugin-file). It becomes a separate plugin on their account
* **A marketplace or the directory**: for a wider audience, put the plugin in a Git repository as a folder, as [Plugin structure and testing](/docs/plugins/build) describes, then share it through [your own marketplace](https://code.claude.com/docs/en/plugins/create-marketplace) or [the directory](/docs/directory/publish)

### Share the plugin

When you share a plugin, each person you name gets it in their list of plugins. To share with specific people:

**1. Open the plugin and select Share**

Open the plugin from [your plugins](https://claude.ai/customize/plugins/yours) in claude.ai or the desktop app, and select **Share** at the top of its page. The plugin's menu in your plugins list has the same **Share** item.

**2. Add people**

Add each person by name or email address, then confirm the share.

### What the people you share with get

**Share** reaches only members of your organization, and the people you share with can use the plugin but not change it:

* **Who you can share with**: members of the organization you're in. If you enter the email address of someone who isn't a member yet, they're invited to join your organization first, where your organization lets members send invitations. On Enterprise, where an Owner has turned on **Share with groups**, you can also add a user group. To reach someone in another organization or on a personal plan, send them the plugin file instead. **Share** has no option for the whole organization. To reach everyone, [publish the plugin to your organization](#publish-a-plugin-to-your-organization)
* **What they see**: a notice in claude.ai that you shared the plugin, and the plugin listed among their plugins
* **What stays off**: these shares stay turned off until the person turns them on:
  * **On a Team plan**: anything you share
  * **On an Enterprise plan**: a plugin with more than one skill, or with commands, agents, hooks, or connectors
  * **Through a user group**: anything that reaches the person only through a user group
* **What can arrive turned on**: on an Enterprise plan, [a skill you share on its own](/docs/skills/how-to#share-or-package-your-skill) can arrive turned on for a person you name, even where your list shows the skill as a plugin. This requires [security scanning](/docs/plugins/admin#policy) to be on for your organization, and the skill's scan to pass with no warning. Their notice then says that the skill is on, and they can turn it off
* **What they do**: if the plugin is turned off, open it and turn it on. When the plugin includes something that runs on their computer, such as a local MCP server or a hook, Claude asks them to confirm first
* **What they can change**: nothing in the plugin. They can view it, turn it on or off, and use it. It stays in their list for as long as you share it
* **Your later edits**: people who have the plugin turned on get your new version wherever they use Claude, including chat on the web. A new version can turn the plugin off for them, for example when it adds a hook. They can turn it back on
* **Connectors**: your connector sign-ins aren't shared. Each person adds or connects the plugin's connectors with their own account, as [Bundled connectors](/docs/plugins/overview#bundled-connectors) describes
* **The link**: **Copy link** in the share dialog copies a link to the plugin's page, which only people you've shared the plugin with can open. When a published copy is available to everyone in your organization, **Copy link** copies a link to that copy instead, which anyone in your organization can open

### Stop sharing a plugin

When you stop sharing a plugin with someone, the plugin stops loading for them. To stop sharing, select **Share** again and remove the person from the list of people with access.

### If you can't share a plugin

You can share only a plugin you created or uploaded yourself, not one you added from a marketplace or that your organization provides. If **Share** appears on any other plugin, it only copies a link to the plugin's page or shows who has access. On your own plugin, these are the cases where you can't share:

* **The share dialog says "Direct sharing is turned off for your organization"**: sharing between members is off for your organization or for your role. Ask an Owner to turn it on, and point them to [Let members share plugins with each other](/docs/plugins/admin#let-members-share-plugins-with-each-other). Until an Owner turns it on, you can open **Share** to remove people, but you can't add anyone
* **Share is missing and plugins and skills are turned off for your organization**: ask an Owner to turn them on, and point them to [Turn plugins and skills off for everyone](/docs/plugins/admin#turn-plugins-and-skills-off-for-everyone)
* **Share is missing or only copies a link, and the plugin hasn't passed your organization's security scan**: you can't share it while the scan runs, after the scan blocks it, or when the scan can't finish
* **You're on a personal plan**: sharing with specific people needs a Team or Enterprise plan. **Share** either offers an upgrade to a Team plan or doesn't appear

## Publish a plugin to your organization

Publishing puts your plugin in your organization's library, where an Owner decides who can find and install it. It's available on Team and Enterprise plans, and whether you can do it depends on the **Publishing** setting an Owner has chosen for your organization.

Sharing reaches only the people you name and needs no approval. Publishing can reach the whole organization, and under the **Requires review** setting it waits for an Owner to approve it. If you can approve what members publish, your own plugin can skip that review.

To publish, open the plugin from [your plugins](https://claude.ai/customize/plugins/yours) and select **Publish to org** at the top of its page. This is what happens next under each **Publishing** setting:

* **Requires review**: you submit the plugin for review and propose how it installs for members: **Available to install**, **Installed by default**, or **Required**. The version you submit is frozen, so edits you make afterward aren't part of the request. The reviewer sees your proposal and can change it before approving. An Owner approves or denies it, and you can't approve your own submission. You get the decision by email
* **Open**: the plugin is published without review. Where your organization scans what members publish, it goes live after the security scan passes
* **Off**: your organization doesn't accept plugins from members, and **Publish to org** doesn't appear on your plugin

On a Team plan, the **Publishing** setting is **Open** unless an Owner has changed it. [Review plugins that members publish](/docs/plugins/admin#review-plugins-that-members-publish) lists the default for each plan.

You see the result on the plugin's own page, which shows whether the submission is waiting for review, denied, or published:

* **While it's waiting**: you can withdraw it from the plugin's page
* **If it's denied**: the page shows the date and the reviewer's reason, and **Publish to org** is available again so that you can revise the plugin and submit a new request
* **After a version is published**: later edits reach your organization only when you publish again

## Next steps

* [Create a plugin with Claude](/docs/plugins/create-with-claude): make a plugin in claude.ai or the desktop app with Claude's help
* [Manage plugins for your organization](/docs/plugins/admin): if you're an Owner, turn sharing and publishing on or off for members
* [Plugin structure and testing](/docs/plugins/build): write the plugin as a folder for a marketplace or the directory