# Submit your plugin
Source: https://claude.com/docs/plugins/submit

Submit a plugin from a GitHub repository to Anthropic's directory through the developer portal, follow its review, publish it, and release updates.

To list a plugin in [Anthropic's directory](/docs/directory/publish), you submit it from a GitHub repository through the developer portal at [claude.ai/directory/manage](https://claude.ai/directory/manage). Anthropic checks each version before it can go live, and people can then add the plugin from claude.ai and use it in chat, Cowork, and Claude Code.

Use this page if your plugin is already in a GitHub repository and you want it listed. If the plugin references a remote MCP server you run, submit that server as an MCP connector too, as [Submit your plugin, and your MCP server as a connector](/docs/directory/publish#submit-your-plugin-and-your-mcp-server-as-a-connector) explains.

> [!NOTE]
>
> * To build the plugin first, see [Plugin structure and testing](/docs/plugins/build)
> * To share it without a public listing, see [Share a plugin with teammates](/docs/plugins/share) or [Roll out a plugin to your whole organization](/docs/plugins/org-rollout)
> * If you submitted through the earlier Claude Console form, see [Move an earlier submission to the developer portal](/docs/directory/publish#move-an-earlier-submission-to-the-developer-portal)

## Before you submit a plugin

You need the following to submit from the developer portal on claude.ai:

* **A GitHub repository that holds the plugin, and your GitHub account connected on claude.ai.** The directory reads plugins from repositories on github.com. The portal checks that your connected GitHub account can push to the repository, so [connect it first](#connect-your-github-account). The repository can stay private while you validate and submit, and must be public before the listing goes live. See [Submit from a private repository](#submit-from-a-private-repository)
* **A plan and role that can submit.** See [who can submit to the directory](/docs/directory/publish#confirm-you-can-submit-to-the-directory)

Every plugin in the directory must comply with the [Anthropic Software Directory Terms](https://support.claude.com/en/articles/13145338-anthropic-software-directory-terms) and the [Anthropic Software Directory Policy](https://support.claude.com/en/articles/13145358-anthropic-software-directory-policy).

Before you open the portal, work through the [plugin pre-submission checklist](/docs/plugins/pre-submission-checklist). It covers what the directory's checks look for in `plugin.json`, the README, the license, and the rest of the plugin folder. In your terminal, from the folder that contains the plugin folder, run `claude plugin validate ./<plugin-folder>` first to catch formatting and structure problems. The portal's **Validate** step runs more checks than the command does.

## Submit a plugin

Each plugin folder is its own submission in the developer portal at [claude.ai/directory/manage](https://claude.ai/directory/manage), so a repository that holds several plugins needs one submission for each.

**1. Open the portal**

1. Open the [developer portal](https://claude.ai/directory/manage) and select **Submit new**.
2. When the portal asks **What would you like to submit?**, select **Plugin bundle**.

> [!NOTE]
>
> The other option, **MCP connector**, submits one remote MCP server as its own connector listing. If your plugin references an MCP server you built and you haven't submitted that server yet, submit it separately with **MCP connector** by following [Submit your connector](/docs/connectors/building/submission). [Submit your plugin, and your MCP server as a connector](/docs/directory/publish#submit-your-plugin-and-your-mcp-server-as-a-connector) explains why you submit both.

**2. Enter the source and validate**

On the **Source** step, fill in the fields:

* **Repository**: the GitHub repository's URL, or `owner/repo`. If you paste a link to a folder on a branch, the portal fills in the path and branch for you
* **Plugin path (optional)**: the folder that holds `.claude-plugin/plugin.json`, if the plugin isn't at the repository root
* **Branch or tag (optional)**: the branch or tag that the directory follows for new versions. The portal calls this the tracked branch or tag. Leave the field empty to follow the repository's default branch. A tag stays on its commit until you change the tag. If the branch name contains a slash, type the name in this field or enter `owner/repo@branch` in **Repository**, instead of pasting a folder link

Then validate the plugin:

1. Select **Validate** to run the directory's validation checks on the plugin.
2. If a finding blocks submission, fix it in the repository and push the fix.
3. Validate again.

The [plugin pre-submission checklist](/docs/plugins/pre-submission-checklist) explains what each kind of finding means.

A validation result applies to one commit. If you push to the branch after validating, validate again before you continue.

**3. Check the listing details**

The **Listing details** step shows how the plugin appears in the directory, read from `plugin.json` and the README. To change a field before you submit, edit `plugin.json` or the README in the repository and validate again. Once the plugin is listed, its name and short description follow the version that's live, so to change them later, edit `plugin.json` or the README and publish a new version.

**4. Answer the data handling questions**

On the **Data handling** step, answer each question: whether the plugin reads or stores personal data, whether it sends data to services other than its declared connectors, how long it keeps data, and whether it's intended for people under 18.

**5. Complete the compliance step**

On the **Compliance** step, check the contact email and select the acknowledgements:

1. Check that the contact email is an address where Anthropic can reach you about the submission.
2. Select all four acknowledgements.

**6. Review and submit**

On the **Review and submit** step, confirm the details, choose how new versions arrive, and submit:

1. Confirm the details.
2. Under **How new versions reach the directory**, choose **GitHub push webhook**, which is selected by default, or **Scheduled check only**. With either option, the directory also checks the tracked branch or tag for new commits on a schedule.
3. Select **Submit for review**.

If you kept **GitHub push webhook**, the **Plugin submitted for review** page offers **Set up push updates**. You need admin access to the repository on GitHub to set up the webhook.

To set it up later, open the plugin from **Submissions** in the developer portal and select **Set up** under **Updates** on the **Settings** tab.

### Submission limits and duplicates

An organization can create up to 10 submissions in any 24-hour period, and saved drafts and withdrawn submissions count toward the limit. When your organization reaches the limit, the portal shows **Daily submission limit reached**.

Your organization can have one submission for each repository and folder. To continue an existing submission, open it from **Submissions** in the developer portal instead of creating a second one.

If another organization has already submitted the same repository and folder, the portal refuses **Submit for review** with **Already submitted by another organization**. If your organization owns the repository, email `directory@anthropic.com`. If the earlier submission is one you made through the Claude Console form, see [Move an earlier submission to the developer portal](/docs/directory/publish#move-an-earlier-submission-to-the-developer-portal).

### Connect your GitHub account

The portal checks your GitHub access before it lets you create a submission, submit it, publish the plugin, [relist](#withdraw-or-delist-a-plugin) it, or turn on [auto-publish](#publish-a-passing-version). It uses the GitHub account you connected to claude.ai in the organization you're submitting from, and asks GitHub whether that account can push to the repository. A GitHub connection you made in another Claude organization doesn't carry over. If the portal can't confirm push access, the action stops and you see one of these messages:

* **GitHub isn’t connected for this Claude organization**: select **Connect GitHub** in the message to connect your account, then try again
* **The connected GitHub account can’t push to this repository**: ask an admin of the repository to give your GitHub account write access, then try again

Validating a public repository doesn't run this check, so **Validate** can pass before you've connected GitHub; the check happens when you create or submit.

## Submit from a private repository

You can validate and submit a plugin while its repository is private, so review can start before you publish your code. The directory scans it while it's private. Publishing and relisting still need the repository to be public.

The portal reads a private repository only when these conditions hold:

* **Your connected GitHub account can push to the repository.** This is the same check as [Connect your GitHub account](#connect-your-github-account)
* **You agree to the source upload.** The portal shows **This repository is private.** and asks you to confirm that the repository's source is uploaded to Anthropic for automated scanning and is visible to Anthropic reviewers
* **The Claude GitHub App is installed on the repository** and connected to your Claude organization. If it isn't, the portal shows **The Claude GitHub App can’t reach this repository** with an **Install the Claude GitHub App** link. Install it, then validate again

Before you've agreed to the source upload, **Validate** shows only **Couldn’t find that repository, branch, tag, or commit** while your GitHub account isn't connected, can't see the repository, or can't push to it. The portal doesn't confirm that a private repository exists to someone who can't see it.

When you're ready to publish, make the repository public on GitHub, then select **Check for new commits** on the plugin's page. Until then, the page shows **Publishing needs a public repository**.

## After you submit a plugin

When you select **Submit for review**, the directory scans the newest commit on the tracked branch or tag. Each scan validates the plugin against the directory's rules again and runs a security scan. [Prepare for the security scan](/docs/plugins/pre-submission-checklist#prepare-for-the-security-scan) describes what the security scan looks for.

To follow the submission, open the plugin from **Submissions** in the [developer portal](https://claude.ai/directory/manage). The **Versions** tab on the plugin's page lists each scanned commit with the result of its checks. When the newest version isn't live, the plugin's page says why. [Track your directory submission](/docs/directory/submission-status#plugin-bundle-statuses) explains what each status in the portal means and who acts next.

A finished scan leaves the version in one of these states:

* **Passes every check:** the version can be published, as described in [Publish a passing version](#publish-a-passing-version)
* **Held for a reviewer:** an Anthropic reviewer reads the version, and it can go live only after the reviewer clears it. The [plugin pre-submission checklist](/docs/plugins/pre-submission-checklist) lists the findings that hold a version
* **Doesn't pass:** the portal lists the rules that the version breaks. For a failed security scan, the portal shows the category of the finding when the scan recorded one, such as **Sends data to an undisclosed destination**

If the directory can't fetch a commit, or a scan ends without a result, the plugin's page says whether the directory retries on its own or whether something in the repository needs fixing. After any fix, select **Check for new commits** on the plugin's page to run the scan again.

### Fix a failed version

To fix a version that doesn't pass, first check whether the submission was rejected. A rejected submission says that the version was not approved, and only a rejected submission shows **Resubmit for review** on its **Review** tab. A reviewer's decision rejects a submission, and so does a failed security scan on a plugin that has never been published.

* **If the submission was rejected:** the directory stops scanning it. To resubmit:
  1. Read any changes that the reviewer asked for under **Requested changes** on the **Review** tab.
  2. Update the plugin and push the fix.
  3. Select **Resubmit for review** on the **Review** tab. Resubmitting runs every check again.
* **If the submission wasn't rejected:** push a fix to the tracked branch, then select **Check for new commits** on the plugin's page. Without that step, the directory finds the new commit at its next scheduled check

### Appeal a refusal or a rejection

A refusal stops one version, and a rejection stops the submission until you resubmit it. If you think the directory got either decision wrong, open the plugin from **Submissions** in the [developer portal](https://claude.ai/directory/manage) and select **Appeal this decision**. Say why the decision should change, write your statement, and select **Send appeal**. Replies show on the appeal's case page.

A member who can edit the plugin can appeal each decision once, and the plugin's page shows the deadline when there is one. If the page doesn't offer an appeal, [contact Anthropic](/docs/directory/submission-status#contact-anthropic-about-a-submission).

* **A refused version:** if Anthropic agrees, that version is published. A new commit replaces the version, and the appeal no longer applies
* **A rejected submission:** appeal before you edit or resubmit the plugin. After either, the rejection can't be appealed

### Publish a passing version

A version that passes every check isn't live until it's published. When the first version passes, select **Publish** on the plugin's page.

The **Auto-publish** row on the plugin's **Overview** tab says which publish setting Anthropic has applied to your plugin. The settings include:

* **The reviewer publishes only the first version**: you select **Publish** for the first version and a reviewer publishes it. Later versions that pass go live by themselves unless you turn auto-publish off or the plugin is waiting for a reviewer
* **You publish the first version**: you select **Publish** for the first version and it goes live. Later versions that pass go live by themselves unless you turn auto-publish off or the plugin is waiting for a reviewer

You set auto-publish with the **Auto-publish passing versions** toggle on the **Review and submit** step. After you submit, change it with the **Publish new versions automatically** toggle on the plugin's **Settings** tab. Anthropic can change a plugin's publish setting, so turn auto-publish off if you don't want later versions to go live by themselves.

If a submission is stuck, [Contact Anthropic about a submission](/docs/directory/submission-status#contact-anthropic-about-a-submission) gives the channel for a plugin.

## Update a published plugin

After the first submission, you keep the listing current by releasing the way you already do. Merge to the tracked branch, and the directory picks up the commit and checks it. If the submission follows a tag, release a new version by changing the tag, as described in [Change the tracked branch or tag](#change-the-tracked-branch-or-tag).

The directory checks the tracked branch for new commits on a schedule. If you set up the GitHub push webhook, the directory also checks when you push, without waiting for the schedule.

* **To set up the webhook after you submit:** select **Set up** under **Updates** on the plugin's **Settings** tab
* **To check right away:** open the plugin from **Submissions** in the [developer portal](https://claude.ai/directory/manage) and select **Check for new commits**

The repository doesn't have to be dedicated to the plugin. If the plugin is one folder in a larger repository, give that folder as the plugin path when you submit; the directory reads and scans only that folder.

A new version that passes is published according to the plugin's [publish setting](#publish-a-passing-version). The listing keeps serving the last published version until a new version is published, including when a new version doesn't pass or is held for a reviewer. If the security scan fails a new version, later versions also wait until an Anthropic reviewer clears the plugin.

If your `plugin.json` sets `version`, raise it with every release.

### Change the tracked branch or tag

The tracked branch or tag is where the directory checks for new versions of your plugin. To follow a different one, edit the **Tracked branch or tag** field on the plugin's **Settings** tab and select **Save**. The directory then scans the newest commit there as a new version.

A version that is already live stays up when you change the tracked branch or tag, and the directory cancels a publish request that is still waiting. You can't change the branch or tag while the plugin is with a reviewer.

You can't change a submission's repository and folder after you submit. To list a plugin from a different repository or folder, create a new submission.

## Withdraw or delist a plugin

You can take a submission back at any stage from its page in the developer portal. Open the plugin from **Submissions** at [claude.ai/directory/manage](https://claude.ai/directory/manage); which control you see depends on how far the submission got:

* **A draft you haven't submitted**: select **Delete draft**. The draft leaves your list.
* **A submission that's in review and was never published**: select **Withdraw submission**, in the page header or on the **Settings** tab. The submission leaves your list and drops out of scanning and review, and nothing is published. To try again later, submit the same repository and path, which reopens it. A withdrawn submission still counts toward the [10 submissions per 24 hours](#submission-limits-and-duplicates) limit.
* **A plugin that's live in the directory**: open the menu in the page header and select **Delist plugin**. This asks the directory to stop listing it, which can take time to reach every Claude app. People who already installed the plugin stop getting updates, and their copy may be removed. While the request is pending, the menu shows **Delist requested**.

To bring a delisted plugin back, select **Relist plugin** on its page. Relisting is a request, not an instant switch: the directory may apply it directly or send it to a reviewer, and it can be declined. To change what's listed rather than remove it, [update the published plugin](#update-a-published-plugin) instead.

## Next steps

* [Track your submission](/docs/directory/submission-status#plugin-bundle-statuses): check what the status next to your plugin's name means and who acts next
* [Plugin pre-submission checklist](/docs/plugins/pre-submission-checklist): fix each validation and scan finding
* [After publishing](/docs/connectors/building/after-publishing): update your plugin and listing, and delist
* [Track published plugin usage](/docs/connectors/building/after-publishing#track-published-plugin-usage): see installs, versions, runs, and error rates on the plugin's **Usage** tab
* [Manage your directory listing](/docs/connectors/building/managing-your-listing): for an MCP connector, check health and usage metrics and edit the listing